---
title: Claude Sonnet 5.6
url: https://platform.claude.com/docs/en/models/sonnet-5-6/overview
description: "Claude Sonnet 5.6 at a glance: what it's for, model IDs on every platform, context window, output limits, pricing, availability, and the guides and resources for building with it."
---

**Latest.** Released December 21, 2026.

The best combination of speed and intelligence

Model ID: `claude-sonnet-5-6`

Context window: 1M tokens · Max output: 128K tokens · Input pricing: $2 / MTok · Output pricing: $10 / MTok

[Announcement](https://www.anthropic.com/claude-opus-5-6-and-sonnet-5-6) · [What’s new](https://platform.claude.com/docs/en/models/sonnet-5-6/whats-new-sonnet-5-6) · [Migration guide](https://platform.claude.com/docs/en/models/sonnet-5-6/migration-guide)

Let Claude help you build with Claude Sonnet 5.6

Migrate an existing project:

```text
/claude-api migrate this project to claude-sonnet-5-6
```

Check what would break:

```text
/claude-api list what breaks moving to claude-sonnet-5-6. Don’t edit code.
```

Update prompts:

```text
/claude-api update this project’s prompts for claude-sonnet-5-6. Only fix behavior that I confirm.
```

Start fresh:

```text
/claude-api build a small app that uses claude-sonnet-5-6
```

## About Claude Sonnet 5.6

Claude Sonnet 5.6 is built for well-scoped coding, agent, and enterprise workloads. Typical uses include bug fixes, targeted code generation, data analysis, content creation, visual understanding, and agentic tool use. Adaptive [thinking](https://platform.claude.com/docs/en/build-with-claude/thinking) is always on, and you control its depth with [effort](https://platform.claude.com/docs/en/build-with-claude/effort).

## Guides

<CardGroup cols={3}>
  <Card title="What’s new" icon="sparkle" href="https://platform.claude.com/docs/en/models/sonnet-5-6/whats-new-sonnet-5-6">
    Review the capabilities and breaking changes in Claude Sonnet 5.6.
  </Card>

  <Card title="Prompting" icon="lightbulb" href="https://platform.claude.com/docs/en/build-with-claude/prompt-engineering/prompting-claude-sonnet-5-6">
    Get the best results from Claude Sonnet 5.6.
  </Card>

  <Card title="Migration" icon="arrows-left-right" href="https://platform.claude.com/docs/en/models/sonnet-5-6/migration-guide">
    Move your code from an earlier model to Claude Sonnet 5.6.
  </Card>
</CardGroup>

## Specifications

### Model IDs

| Platform | Model ID |
| :---- | :---- |
| Claude API | `claude-sonnet-5-6` |
| [Amazon Bedrock (bedrock-runtime)](https://platform.claude.com/docs/en/build-with-claude/claude-on-amazon-bedrock-legacy) | `global.anthropic.claude-sonnet-5-6` |
| [Claude Models on Google Cloud (Google managed)](https://platform.claude.com/docs/en/build-with-claude/claude-models-on-google-cloud/google-managed) | `claude-sonnet-5-6` |
| [Microsoft Foundry](https://platform.claude.com/docs/en/build-with-claude/claude-in-microsoft-foundry) | `claude-sonnet-5-6` |
| [Claude Platform on AWS](https://platform.claude.com/docs/en/build-with-claude/claude-platform-on-aws) | `claude-sonnet-5-6` |
| [Claude Models on Google Cloud (Anthropic managed)](https://platform.claude.com/docs/en/build-with-claude/claude-models-on-google-cloud/anthropic-managed) | `claude-sonnet-5-6` |

### Pricing

| Feature | Value |
| :---- | :---- |
| Input | $2 / MTok |
| Output | $10 / MTok |
| [5m cache write](https://platform.claude.com/docs/en/build-with-claude/prompt-caching) | $2.50 / MTok |
| [1h cache write](https://platform.claude.com/docs/en/build-with-claude/prompt-caching) | $4 / MTok |
| [Cache read](https://platform.claude.com/docs/en/build-with-claude/prompt-caching) | $0.10 / MTok |
| [Batch API](https://platform.claude.com/docs/en/build-with-claude/batch-processing) | 50% discount on input and output |

[Full price list](https://platform.claude.com/docs/en/about-claude/pricing)

### Capabilities

| Feature | Value |
| :---- | :---- |
| [Context window](https://platform.claude.com/docs/en/build-with-claude/context-windows) | 1M tokens |
| Max output | 128K tokens |
| [Thinking](https://platform.claude.com/docs/en/build-with-claude/thinking) | Adaptive (always on) |
| [Default effort](https://platform.claude.com/docs/en/build-with-claude/effort) | `medium` |
| Comparative latency | Fast |
| Input → output | Text and images → text |
| Reliable knowledge cutoff | Oct 2026 |
| Training data cutoff | Oct 2026 |

### Availability

| Feature | Value |
| :---- | :---- |
| [Status](https://platform.claude.com/docs/en/about-claude/model-deprecations) | Active (latest) |
| Released | December 21, 2026 |
| Retirement | Not sooner than December 21, 2027 |
| Platforms | Claude API, [Amazon Bedrock (bedrock-runtime)](https://platform.claude.com/docs/en/build-with-claude/claude-on-amazon-bedrock-legacy), [Claude Models on Google Cloud (Google managed)](https://platform.claude.com/docs/en/build-with-claude/claude-models-on-google-cloud/google-managed), [Microsoft Foundry](https://platform.claude.com/docs/en/build-with-claude/claude-in-microsoft-foundry), [Claude Platform on AWS](https://platform.claude.com/docs/en/build-with-claude/claude-platform-on-aws), [Claude Models on Google Cloud (Anthropic managed)](https://platform.claude.com/docs/en/build-with-claude/claude-models-on-google-cloud/anthropic-managed) |

## Compare models

| Model | Context | Max output | Price / MTok | Latency | Thinking | Default effort | Knowledge cutoff |
| :---- | :---- | :---- | :---- | :---- | :---- | :---- | :---- |
| [Claude Fable 5.2](https://platform.claude.com/docs/en/models/fable-5-2/overview) | 1M | 128K | $8 / $40 | Moderate | Adaptive (always on) | `high` | Jun 2026 |
| [Claude Opus 5.6](https://platform.claude.com/docs/en/models/opus-5-6/overview) | 1M | 128K | $4 / $20 | Moderate | Adaptive (always on) | `medium` | Oct 2026 |
| **Claude Sonnet 5.6** (this model) | 1M | 128K | $2 / $10 | Fast | Adaptive (always on) | `medium` | Oct 2026 |
| [Claude Haiku 5.5](https://platform.claude.com/docs/en/models/haiku-5-5/overview) | 1M | 128K | From $0.10 / $0.50 | Fastest | Adaptive | `medium` | Jun 2026 |

* **Context:** 1M tokens is roughly 555k words or 2.5M Unicode characters on the current tokenizer (introduced with Claude Opus 4.7); models before it fit about 750k words in 1M tokens. 200k tokens is roughly 150k words.
* **Max output:** Synchronous Messages API limit. On the Message Batches API, Claude Opus 5.5, Claude Opus 5, Claude Sonnet 5.5, Claude Sonnet 5, Claude Haiku 5.5, Claude Opus 4.8, Claude Opus 4.7, Claude Opus 4.6, and Claude Sonnet 4.6 support up to 300k output tokens with the output-300k-2026-03-24 beta header.
* **Price / MTok:** Input / output, base price per million tokens. Batch API requests are 50% off; prompt caching reads cost 10% of the base input price (2.5% on Claude Fable 5.2, Claude Mythos 5.2, Claude Fable 5.1, and Claude Mythos 5.1, 5% on Claude Opus 5.6, Claude Opus 5.5, Claude Sonnet 5.6, and Claude Sonnet 5.5). See Pricing for the full list.
* **Latency:** Comparative latency, relative to the current lineup, as published in the models overview. Actual latency depends on prompt length, output length, and thinking effort.
* **Thinking:** Adaptive thinking lets the model decide how much to think, steered by effort. Extended thinking is the manual budget\_tokens mode on earlier models.
* **Default effort:** The effort parameter’s default on the Claude API. Models without a value don’t support the parameter.
* **Knowledge cutoff:** Reliable knowledge cutoff: the date through which the model’s knowledge is most extensive and reliable.

## Reference

<CardGroup cols={3}>
  <Card title="Request requirements" icon="check" href="https://platform.claude.com/docs/en/models/sonnet-5-6/migration-guide#request-requirements">
    Settings that can return a 400 error, such as forced tool use, prefill, and sampling parameters.
  </Card>

  <Card title="Preserved thinking" icon="brain" href="https://platform.claude.com/docs/en/build-with-claude/preserved-thinking">
    Why editing earlier turns can return a 400 error when you send thinking blocks back.
  </Card>

  <Card title="System prompt" icon="text" href="https://platform.claude.com/docs/en/release-notes/system-prompts/claude-sonnet-5-6">
    The system prompt Claude Sonnet 5.6 uses on claude.ai and the Claude apps.
  </Card>

  <Card title="Choosing the right model" icon="compass" href="https://platform.claude.com/docs/en/about-claude/models/choosing-a-model">
    How to weigh capabilities, speed, and cost.
  </Card>

  <Card title="Model IDs and versioning" icon="fingerprint" href="https://platform.claude.com/docs/en/about-claude/models/model-ids-and-versions">
    How model IDs, aliases, and pinned snapshots work.
  </Card>

  <Card title="Models API" icon="code" href="https://platform.claude.com/docs/en/api/models/list">
    How to query a model’s limits and capabilities from code.
  </Card>
</CardGroup>

## Additional resources

<CardGroup cols={3}>
  <Card title="System card" icon="file" href="https://www.anthropic.com/document/claude-opus-5-6-sonnet-5-6-system-card">
    Safety evaluations and deployment decisions for Claude Sonnet 5.6.
  </Card>

  <Card title="Announcement" icon="rocket" href="https://www.anthropic.com/claude-opus-5-6-and-sonnet-5-6">
    The Claude Sonnet 5.6 launch post on anthropic.com.
  </Card>
</CardGroup>