---
title: Claude Sonnet 5.6 migration guide
url: https://platform.claude.com/docs/en/models/sonnet-5-6/migration-guide
description: Switch to Claude Sonnet 5.6 from earlier Sonnet models or a Haiku model with this migration guide. The guidance to enable Claude Sonnet 5.6 includes the new model ID, settings that return errors, thinking changes, and a checklist for each starting model.
---

Let Claude help you migrate your code

Migrate an existing project:

```text
/claude-api migrate this project to claude-sonnet-5-6
```

Check what would break:

```text
/claude-api list what breaks moving to claude-sonnet-5-6. Don’t edit code.
```

Explain it:

```text
Read https://platform.claude.com/docs/en/models/sonnet-5-6/migration-guide and explain what changes moving to Claude Sonnet 5.6
```

<Note>
  This guide covers migrating [Messages API](https://platform.claude.com/docs/en/build-with-claude/working-with-messages) code. If you use [Claude Managed Agents](https://platform.claude.com/docs/en/managed-agents/overview), follow the [steps for moving an agent to a new model](https://platform.claude.com/docs/en/managed-agents/migration#prepare-for-the-new-model).
</Note>

<Where from-model="sonnet-5-5" label="Claude Sonnet 5.5">

The biggest changes from Claude Sonnet 5.5 are that [thinking can’t be disabled](https://platform.claude.com/docs/en/models/sonnet-5-6/migration-guide#turn-off-up-front-thinking) and that [edits to earlier turns](https://platform.claude.com/docs/en/models/sonnet-5-6/migration-guide#keep-earlier-turns-unchanged) return errors by default. The default effort also drops from `high` to `medium`. The [price per token](https://platform.claude.com/docs/en/about-claude/pricing) is the same.

Other starting models need more steps, so select yours under **Migrating from**. For a Sonnet model before Claude Sonnet 4, select Claude Sonnet 4.

</Where>

<Where from-model="sonnet-5" label="Claude Sonnet 5">

The biggest changes from Claude Sonnet 5 are that [thinking can’t be disabled](https://platform.claude.com/docs/en/models/sonnet-5-6/migration-guide#turn-off-up-front-thinking) and that [forced tool use](https://platform.claude.com/docs/en/models/sonnet-5-6/migration-guide#forced-tool-use) and [edits to earlier turns](https://platform.claude.com/docs/en/models/sonnet-5-6/migration-guide#keep-earlier-turns-unchanged) return errors. The default effort also drops from `high` to `medium`. [Input and output prices](https://platform.claude.com/docs/en/about-claude/pricing) are the same.

</Where>

<Where from-model="sonnet-4-6" label="Claude Sonnet 4.6">

The biggest change from Claude Sonnet 4.6 is that [thinking is always on](https://platform.claude.com/docs/en/models/sonnet-5-6/migration-guide#turn-off-up-front-thinking), even in requests that don’t ask for it. Thinking budgets, sampling parameters, and forced tool use return errors. The [price per token](https://platform.claude.com/docs/en/about-claude/pricing) is lower, but the same text produces about 30 percent more tokens.

</Where>

<Where from-model="sonnet-4-5" label="Claude Sonnet 4.5">

The biggest change from Claude Sonnet 4.5 is that [thinking is always on](https://platform.claude.com/docs/en/models/sonnet-5-6/migration-guide#turn-off-up-front-thinking), even in requests that don’t ask for it. Thinking budgets, sampling parameters, prefill, and forced tool use return errors. The [price per token](https://platform.claude.com/docs/en/about-claude/pricing) is lower, but the same text produces about 30 percent more tokens.

</Where>

<Where from-model="sonnet-4" label="Claude Sonnet 4">

The biggest change from Claude Sonnet 4 is that [thinking is always on](https://platform.claude.com/docs/en/models/sonnet-5-6/migration-guide#turn-off-up-front-thinking), even in requests that don’t ask for it. Thinking budgets, sampling parameters, prefill, and forced tool use return errors. The [price per token](https://platform.claude.com/docs/en/about-claude/pricing) is lower, but the same text produces about 30 percent more tokens. These steps also cover earlier Sonnet models, such as Claude Sonnet 3.7.

</Where>

<Where from-model="haiku-5-5" label="Claude Haiku 5.5">

The biggest changes from Claude Haiku 5.5 are that [thinking can’t be disabled](https://platform.claude.com/docs/en/models/sonnet-5-6/migration-guide#turn-off-up-front-thinking) and that [forced tool use](https://platform.claude.com/docs/en/models/sonnet-5-6/migration-guide#forced-tool-use) and [edits to earlier turns](https://platform.claude.com/docs/en/models/sonnet-5-6/migration-guide#keep-earlier-turns-unchanged) return errors. The [price per token](https://platform.claude.com/docs/en/about-claude/pricing) is higher.

</Where>

<Where from-model="haiku-4-5" label="Claude Haiku 4.5">

The biggest change from Claude Haiku 4.5 is that [thinking is always on](https://platform.claude.com/docs/en/models/sonnet-5-6/migration-guide#turn-off-up-front-thinking), even in requests that don’t ask for it. Thinking budgets, sampling parameters, prefill, and forced tool use return errors. The [price per token](https://platform.claude.com/docs/en/about-claude/pricing) is higher, and the same text produces about 30 percent more tokens.

</Where>

Use the [migration checklist](https://platform.claude.com/docs/en/models/sonnet-5-6/migration-guide#migration-checklist) to track your changes. To plan the move, read [What’s new in Claude Sonnet 5.6](https://platform.claude.com/docs/en/models/sonnet-5-6/whats-new-sonnet-5-6) and check [how long your model stays available](https://platform.claude.com/docs/en/about-claude/model-deprecations).

## Update the model ID

Replace your current model ID, such as <Where from-model="sonnet-5-5" label="Claude Sonnet 5.5">`claude-sonnet-5-5`</Where> <Where from-model="sonnet-5" label="Claude Sonnet 5">`claude-sonnet-5`</Where> <Where from-model="sonnet-4-6" label="Claude Sonnet 4.6">`claude-sonnet-4-6`</Where> <Where from-model="sonnet-4-5" label="Claude Sonnet 4.5">`claude-sonnet-4-5`</Where> <Where from-model="sonnet-4" label="Claude Sonnet 4">`claude-sonnet-4-20250514`</Where> <Where from-model="haiku-5-5" label="Claude Haiku 5.5">`claude-haiku-5-5`</Where> <Where from-model="haiku-4-5" label="Claude Haiku 4.5">`claude-haiku-4-5`</Where>, with the ID for your platform:

| Platform | Claude Sonnet 5.6 |
| ----- | ----- |
| Claude API | `claude-sonnet-5-6` |
| Amazon Bedrock (`bedrock-runtime`) | `global.anthropic.claude-sonnet-5-6` |
| Claude Platform on AWS | `claude-sonnet-5-6` |
| Claude Models on Google Cloud (Anthropic managed) | `claude-sonnet-5-6` |
| Claude Models on Google Cloud (Google managed) | `claude-sonnet-5-6` |
| Microsoft Foundry | `claude-sonnet-5-6` |

The new ID is fixed, with no date suffix or separate alias. Check that the rest of your setup supports it:

* **SDK constants:** To get the model’s constant, update to the [latest version of your SDK](https://platform.claude.com/docs/en/cli-sdks-libraries/overview#latest-versions).
* **Frameworks and gateways:** If yours adapts requests by model ID, use a release that recognizes the new one. Otherwise, it might send settings that the model rejects.
* **Amazon Bedrock endpoints:** The ID is for `bedrock-runtime` (the `InvokeModel` and `Converse` APIs). If you call `bedrock-mantle` and its [supported models](https://platform.claude.com/docs/en/build-with-claude/claude-in-amazon-bedrock#supported-models) don’t include Claude Sonnet 5.6, call `bedrock-runtime` instead. Before you change endpoints, check [support for the features you use](https://platform.claude.com/docs/en/build-with-claude/claude-on-amazon-bedrock-legacy#feature-support), such as token counting.
* **Amazon Bedrock regions:** The `global` prefix lets AWS route your requests worldwide. To keep them in one geography, you need that geography’s prefix. Before you switch, [check which prefixes Claude Sonnet 5.6 takes](https://platform.claude.com/docs/en/build-with-claude/claude-on-amazon-bedrock-legacy#api-model-ids), because it might not take yours.
* **Microsoft Foundry:** Deploy the model with **Custom settings**, and choose its [hosting option](https://platform.claude.com/docs/en/build-with-claude/claude-in-microsoft-foundry#hosting-options), which determines where your prompts are processed. The default, **Hosted on Azure**, [doesn’t support some features](https://platform.claude.com/docs/en/build-with-claude/claude-in-microsoft-foundry#additional-features-not-supported-when-hosted-on-azure) and isn’t available to every Azure subscription.

## Request requirements

A request that breaks one of these rules can return a 400 error:

* **Thinking:** Omit `thinking` (csharp, go: `Thinking`), or set its type to [`"adaptive"`](https://platform.claude.com/docs/en/build-with-claude/thinking). You can’t [turn thinking off](https://platform.claude.com/docs/en/models/sonnet-5-6/migration-guide#turn-off-up-front-thinking) or set a thinking budget.
* **Earlier turns:** When you send thinking blocks back, [keep everything before them unchanged](https://platform.claude.com/docs/en/models/sonnet-5-6/migration-guide#keep-earlier-turns-unchanged).
* **Tool choice:** Use `auto` or `none`. In place of `any` or `tool`, use an [alternative to forced tool use](https://platform.claude.com/docs/en/agents-and-tools/tool-use/define-tools#alternatives-to-forced-tool-use).
* **Sampling parameters:** Omit [`temperature`, `top_p`, and `top_k`](https://platform.claude.com/docs/en/build-with-claude/thinking/reference/configuration#sampling-parameters).
* **Prefill:** Don’t end `messages` (csharp, go: `Messages`) with a prefilled assistant turn.

This request follows the rules and sets [effort](https://platform.claude.com/docs/en/build-with-claude/effort), the only request parameter that controls how much the model thinks:

<CodeGroup>
  <CodeGroupItem>
    This request sends the access token from your [CLI sign-in](https://platform.claude.com/docs/en/manage-claude/authentication#sign-in-with-the-cli). A workload, such as a CI job, uses a token from [Workload Identity Federation](https://platform.claude.com/docs/en/manage-claude/workload-identity-federation#authenticate-from-your-workload) instead. If you have a Developer API key, [send the key in place of the token](https://platform.claude.com/docs/en/manage-claude/api-keys#run-the-docs-samples-with-a-key).

    ```bash cURL
    curl https://api.anthropic.com/v1/messages \
      -H "Authorization: Bearer $(ant auth print-credentials --access-token)" \
      -H "anthropic-version: 2026-10-21" \
      -H "content-type: application/json" \
      -d '{
        "model": "claude-sonnet-5-6",
        "max_tokens": 4096,
        "messages": [{
          "role": "user",
          "content": "Analyze the trade-offs between microservices and monolithic architectures"
        }],
        "output_config": {
          "effort": "medium"
        }
      }'
    ```
  </CodeGroupItem>

  ```bash CLI
  ant messages create \
    --model claude-sonnet-5-6 \
    --max-tokens 4096 \
    --output-config '{effort: medium}' \
    --message '{role: user, content: "Analyze the trade-offs between microservices and monolithic architectures"}'
  ```

  ```python Python
  client = anthropic.Anthropic()

  response = client.messages.create(
      model="claude-sonnet-5-6",
      max_tokens=4096,
      messages=[
          {
              "role": "user",
              "content": "Analyze the trade-offs between microservices and monolithic architectures",
          }
      ],
      output_config={"effort": "medium"},
  )

  print(f"Stop reason: {response.stop_reason}")
  for block in response.content:
      if block.type == "text":
          print(block.text)
  ```

  ```typescript TypeScript
  const client = new Anthropic();

  const response = await client.messages.create({
    model: "claude-sonnet-5-6",
    max_tokens: 4096,
    messages: [
      {
        role: "user",
        content: "Analyze the trade-offs between microservices and monolithic architectures"
      }
    ],
    output_config: {
      effort: "medium"
    }
  });

  console.log(`Stop reason: ${response.stop_reason}`);
  const textBlock = response.content.find((block) => block.type === "text");
  console.log(textBlock?.text);
  ```

  ```csharp C#
  AnthropicClient client = new();

  var parameters = new MessageCreateParams
  {
      Model = Model.ClaudeSonnet5_6,
      MaxTokens = 4096,
      Messages = [
          new UserMessageParam
          {
              Content = "Analyze the trade-offs between microservices and monolithic architectures"
          }
      ],
      OutputConfig = new OutputConfig
      {
          Effort = Effort.Medium
      }
  };

  var message = await client.Messages.Create(parameters);
  Console.WriteLine($"Stop reason: {message.StopReason?.Raw()}");
  foreach (var block in message.Content)
  {
      if (block.TryPickText(out var textBlock))
      {
          Console.WriteLine(textBlock.Text);
      }
  }
  ```

  ```go Go
  client := anthropic.NewClient()

  response, err := client.Messages.New(context.TODO(), anthropic.MessageNewParams{
  	Model:     anthropic.ModelClaudeSonnet5_6,
  	MaxTokens: 4096,
  	Messages: []anthropic.MessageParam{
  		anthropic.NewUserMessage(anthropic.NewTextBlock("Analyze the trade-offs between microservices and monolithic architectures")),
  	},
  	OutputConfig: anthropic.OutputConfigParam{
  		Effort: anthropic.OutputConfigEffortMedium,
  	},
  })
  if err != nil {
  	log.Fatal(err)
  }
  fmt.Println("Stop reason:", response.StopReason)
  for _, block := range response.Content {
  	if textBlock, ok := block.AsAny().(anthropic.TextBlock); ok {
  		fmt.Println(textBlock.Text)
  	}
  }
  ```

  ```java Java
  AnthropicClient client = AnthropicOkHttpClient.fromEnv();

  MessageCreateParams params = MessageCreateParams.builder()
      .model(Model.CLAUDE_SONNET_5_6)
      .maxTokens(4096L)
      .addUserMessage("Analyze the trade-offs between microservices and monolithic architectures")
      .outputConfig(OutputConfig.builder()
          .effort(OutputConfig.Effort.MEDIUM)
          .build())
      .build();

  Message response = client.messages().create(params);
  response.stopReason().ifPresent(reason -> IO.println("Stop reason: " + reason));
  response.content().stream()
      .flatMap(block -> block.text().stream())
      .forEach(textBlock -> IO.println(textBlock.text()));
  ```

  ```php PHP
  $client = new Client();

  $message = $client->messages->create(
      maxTokens: 4096,
      messages: [
          ['role' => 'user', 'content' => 'Analyze the trade-offs between microservices and monolithic architectures']
      ],
      model: Model::CLAUDE_SONNET_5_6,
      outputConfig: ['effort' => 'medium'],
  );

  echo "Stop reason: {$message->stopReason}", PHP_EOL;
  foreach ($message->content as $block) {
      if ($block instanceof \Anthropic\Messages\TextBlock) {
          echo $block->text, PHP_EOL;
      }
  }
  ```

  ```ruby Ruby
  client = Anthropic::Client.new

  message = client.messages.create(
    model: Anthropic::Model::CLAUDE_SONNET_5_6,
    max_tokens: 4096,
    messages: [
      { role: "user", content: "Analyze the trade-offs between microservices and monolithic architectures" }
    ],
    output_config: {
      effort: "medium"
    }
  )

  puts "Stop reason: #{message.stop_reason}"
  message.content.each do |block|
    puts block.text if block.is_a?(Anthropic::Models::TextBlock)
  end
  ```

  ```rust Rust
  let client = Client::from_env()?;

  let question = MessageParam::user(
      "Analyze the trade-offs between microservices and monolithic architectures",
  );
  let params = MessageCreateParams::builder()
      .model(Model::ClaudeSonnet5_6)
      .max_tokens(4096)
      .messages([question])
      .output_config(OutputConfig::new().effort(EffortLevel::Medium))
      .build();
  let response = client.messages().create(params).await?;

  if let Some(stop_reason) = &response.stop_reason {
      println!("Stop reason: {stop_reason}");
  }
  println!("{}", response.text());
  ```
</CodeGroup>

## Breaking changes

These changes can make a request fail or break the code that handles its response.

### Thinking can’t be disabled

Claude Sonnet 5.6 [accepts only adaptive thinking](https://platform.claude.com/docs/en/models/sonnet-5-6/whats-new-sonnet-5-6#thinking-cant-be-disabled), in which the model determines when and how much to think. A request that turns thinking off returns a 400 `invalid_request_error`:

<Where from-model="sonnet-5-5" label="Claude Sonnet 5.5">

```text wrap
"thinking.type.between_tools" is not supported for this model. Use "thinking.type.adaptive" and to minimize thinking, set "output_config.effort" to "low".
```

</Where>

<Where from-model="sonnet-5 sonnet-4-6 sonnet-4-5 sonnet-4 haiku-5-5 haiku-4-5" label="Claude Sonnet 5 or Claude Sonnet 4.6 or Claude Sonnet 4.5 or Claude Sonnet 4 or Claude Haiku 5.5 or Claude Haiku 4.5">

```text wrap
"thinking.type.disabled" is not supported for this model. Use "thinking.type.adaptive" and to minimize thinking, set "output_config.effort" to "low".
```

</Where>

<Where from-model="sonnet-4-6 sonnet-4-5 sonnet-4 haiku-4-5" label="Claude Sonnet 4.6 or Claude Sonnet 4.5 or Claude Sonnet 4 or Claude Haiku 4.5">

A request that omits `thinking` (csharp, go: `Thinking`) runs without thinking on your current model. On Claude Sonnet 5.6, it runs with thinking and returns no error.

</Where>

If your code runs without thinking, follow these steps:

1. Send `thinking: {"type": "adaptive"}`, or omit the field.
2. Start at `low` effort. At that level, the model thinks less, can skip thinking on simpler requests, and checks its work less.
3. Raise `max_tokens` (java, php: `maxTokens`; csharp, go: `MaxTokens`) by [the amount for your use case](https://platform.claude.com/docs/en/models/sonnet-5-6/migration-guide#thinking-off-use-cases).
4. [Handle thinking blocks](https://platform.claude.com/docs/en/models/sonnet-5-6/migration-guide#thinking-in-responses) in responses.

<Where from-model="sonnet-5-5" label="Claude Sonnet 5.5">

Before, on Claude Sonnet 5.5:

<CodeGroup>
  ```bash cURL
  curl https://api.anthropic.com/v1/messages \
    -H "Authorization: Bearer $(ant auth print-credentials --access-token)" \
    -H "anthropic-version: 2026-10-21" \
    -H "content-type: application/json" \
    -d '{
      "model": "claude-sonnet-5-5",
      "max_tokens": 4096,
      "thinking": {"type": "between_tools"},
      "output_config": {"effort": "high"},
      "messages": [{"role": "user", "content": "..."}]
    }'
  ```

  ```bash CLI
  ant messages create \
    --model claude-sonnet-5-5 \
    --max-tokens 4096 \
    --thinking '{type: between_tools}' \
    --output-config '{effort: high}' \
    --message '{role: user, content: "..."}'
  ```

  ```python Python
  client.messages.create(
      model="claude-sonnet-5-5",
      max_tokens=4096,
      thinking={"type": "between_tools"},
      output_config={"effort": "high"},
      messages=[{"role": "user", "content": "..."}],
  )
  ```

  ```typescript TypeScript
  await client.messages.create({
    model: "claude-sonnet-5-5",
    max_tokens: 4096,
    thinking: { type: "between_tools" },
    output_config: { effort: "high" },
    messages: [{ role: "user", content: "..." }]
  });
  ```

  ```csharp C#
  await client.Messages.Create(new MessageCreateParams
  {
      Model = Model.ClaudeSonnet5_5,
      MaxTokens = 4096,
      Thinking = new ThinkingConfigBetweenTools(),
      OutputConfig = new() { Effort = Effort.High },
      Messages = [new UserMessageParam { Content = "..." }],
  });
  ```

  ```go Go
  client.Messages.New(context.TODO(), anthropic.MessageNewParams{
  	Model:     anthropic.ModelClaudeSonnet5_5,
  	MaxTokens: 4096,
  	Thinking: anthropic.ThinkingConfigParamUnion{
  		OfBetweenTools: &anthropic.ThinkingConfigBetweenToolsParam{},
  	},
  	OutputConfig: anthropic.OutputConfigParam{
  		Effort: anthropic.OutputConfigEffortHigh,
  	},
  	Messages: []anthropic.MessageParam{
  		anthropic.NewUserMessage(anthropic.NewTextBlock("...")),
  	},
  })
  ```

  ```java Java
  MessageCreateParams params = MessageCreateParams.builder()
      .model(Model.CLAUDE_SONNET_5_5)
      .maxTokens(4096L)
      .thinking(ThinkingConfigBetweenTools.builder().build())
      .outputConfig(OutputConfig.builder()
          .effort(OutputConfig.Effort.HIGH)
          .build())
      .addUserMessage("...")
      .build();

  client.messages().create(params);
  ```

  ```php PHP
  $client->messages->create(
      model: Model::CLAUDE_SONNET_5_5,
      maxTokens: 4096,
      thinking: ThinkingConfigBetweenTools::with(),
      outputConfig: OutputConfig::with(effort: Effort::HIGH),
      messages: [['role' => 'user', 'content' => '...']],
  );
  ```

  ```ruby Ruby
  client.messages.create(
    model: Anthropic::Model::CLAUDE_SONNET_5_5,
    max_tokens: 4096,
    thinking: Anthropic::ThinkingConfigBetweenTools.new,
    output_config: { effort: Anthropic::OutputConfig::Effort::HIGH },
    messages: [{ role: "user", content: "..." }]
  )
  ```

  ```rust Rust
  let params = MessageCreateParams::builder()
      .model(Model::ClaudeSonnet5_5)
      .max_tokens(4096)
      .thinking(ThinkingConfigParam::between_tools())
      .output_config(OutputConfig::new().effort(EffortLevel::High))
      .messages([MessageParam::user("...")])
      .build();
  client.messages().create(params).await?;
  ```
</CodeGroup>

</Where>

<Where from-model="sonnet-5 sonnet-4-6 sonnet-4-5 sonnet-4 haiku-5-5 haiku-4-5" label="Claude Sonnet 5 or Claude Sonnet 4.6 or Claude Sonnet 4.5 or Claude Sonnet 4 or Claude Haiku 5.5 or Claude Haiku 4.5">

Before, on a model such as Claude Sonnet 5:

<CodeGroup>
  ```bash cURL
  curl https://api.anthropic.com/v1/messages \
    -H "Authorization: Bearer $(ant auth print-credentials --access-token)" \
    -H "anthropic-version: 2026-10-21" \
    -H "content-type: application/json" \
    -d '{
      "model": "claude-sonnet-5",
      "max_tokens": 4096,
      "thinking": {"type": "disabled"},
      "output_config": {"effort": "high"},
      "messages": [{"role": "user", "content": "..."}]
    }'
  ```

  ```bash CLI
  ant messages create \
    --model claude-sonnet-5 \
    --max-tokens 4096 \
    --thinking '{type: disabled}' \
    --output-config '{effort: high}' \
    --message '{role: user, content: "..."}'
  ```

  ```python Python
  client.messages.create(
      model="claude-sonnet-5",
      max_tokens=4096,
      thinking={"type": "disabled"},
      output_config={"effort": "high"},
      messages=[{"role": "user", "content": "..."}],
  )
  ```

  ```typescript TypeScript
  await client.messages.create({
    model: "claude-sonnet-5",
    max_tokens: 4096,
    thinking: { type: "disabled" },
    output_config: { effort: "high" },
    messages: [{ role: "user", content: "..." }]
  });
  ```

  ```csharp C#
  await client.Messages.Create(new MessageCreateParams
  {
      Model = Model.ClaudeSonnet5,
      MaxTokens = 4096,
      Thinking = new ThinkingConfigDisabled(),
      OutputConfig = new() { Effort = Effort.High },
      Messages = [new UserMessageParam { Content = "..." }],
  });
  ```

  ```go Go
  client.Messages.New(context.TODO(), anthropic.MessageNewParams{
  	Model:     anthropic.ModelClaudeSonnet5,
  	MaxTokens: 4096,
  	Thinking: anthropic.ThinkingConfigParamUnion{
  		OfDisabled: &anthropic.ThinkingConfigDisabledParam{},
  	},
  	OutputConfig: anthropic.OutputConfigParam{
  		Effort: anthropic.OutputConfigEffortHigh,
  	},
  	Messages: []anthropic.MessageParam{
  		anthropic.NewUserMessage(anthropic.NewTextBlock("...")),
  	},
  })
  ```

  ```java Java
  MessageCreateParams params = MessageCreateParams.builder()
      .model(Model.CLAUDE_SONNET_5)
      .maxTokens(4096L)
      .thinking(ThinkingConfigDisabled.builder().build())
      .outputConfig(OutputConfig.builder()
          .effort(OutputConfig.Effort.HIGH)
          .build())
      .addUserMessage("...")
      .build();

  client.messages().create(params);
  ```

  ```php PHP
  $client->messages->create(
      model: Model::CLAUDE_SONNET_5,
      maxTokens: 4096,
      thinking: ThinkingConfigDisabled::with(),
      outputConfig: OutputConfig::with(effort: Effort::HIGH),
      messages: [['role' => 'user', 'content' => '...']],
  );
  ```

  ```ruby Ruby
  client.messages.create(
    model: Anthropic::Model::CLAUDE_SONNET_5,
    max_tokens: 4096,
    thinking: Anthropic::ThinkingConfigDisabled.new,
    output_config: { effort: Anthropic::OutputConfig::Effort::HIGH },
    messages: [{ role: "user", content: "..." }]
  )
  ```

  ```rust Rust
  let params = MessageCreateParams::builder()
      .model(Model::ClaudeSonnet5)
      .max_tokens(4096)
      .thinking(ThinkingConfigParam::disabled())
      .output_config(OutputConfig::new().effort(EffortLevel::High))
      .messages([MessageParam::user("...")])
      .build();
  client.messages().create(params).await?;
  ```
</CodeGroup>

</Where>

After, on Claude Sonnet 5.6:

<CodeGroup>
  ```bash cURL
  curl https://api.anthropic.com/v1/messages \
    -H "Authorization: Bearer $(ant auth print-credentials --access-token)" \
    -H "anthropic-version: 2026-10-21" \
    -H "content-type: application/json" \
    -d '{
      "model": "claude-sonnet-5-6",
      "max_tokens": 20000,
      "thinking": {"type": "adaptive"},
      "output_config": {"effort": "low"},
      "messages": [{"role": "user", "content": "..."}]
    }'
  ```

  ```bash CLI
  ant messages create \
    --model claude-sonnet-5-6 \
    --max-tokens 20000 \
    --thinking '{type: adaptive}' \
    --output-config '{effort: low}' \
    --message '{role: user, content: "..."}'
  ```

  ```python Python
  client.messages.create(
      model="claude-sonnet-5-6",
      max_tokens=20000,
      thinking={"type": "adaptive"},
      output_config={"effort": "low"},
      messages=[{"role": "user", "content": "..."}],
  )
  ```

  ```typescript TypeScript
  await client.messages.create({
    model: "claude-sonnet-5-6",
    max_tokens: 20000,
    thinking: { type: "adaptive" },
    output_config: { effort: "low" },
    messages: [{ role: "user", content: "..." }]
  });
  ```

  ```csharp C#
  await client.Messages.Create(new MessageCreateParams
  {
      Model = Model.ClaudeSonnet5_6,
      MaxTokens = 20000,
      Thinking = new ThinkingConfigAdaptive(),
      OutputConfig = new() { Effort = Effort.Low },
      Messages = [new UserMessageParam { Content = "..." }],
  });
  ```

  ```go Go
  client.Messages.New(context.TODO(), anthropic.MessageNewParams{
  	Model:     anthropic.ModelClaudeSonnet5_6,
  	MaxTokens: 20000,
  	Thinking: anthropic.ThinkingConfigParamUnion{
  		OfAdaptive: &anthropic.ThinkingConfigAdaptiveParam{},
  	},
  	OutputConfig: anthropic.OutputConfigParam{
  		Effort: anthropic.OutputConfigEffortLow,
  	},
  	Messages: []anthropic.MessageParam{
  		anthropic.NewUserMessage(anthropic.NewTextBlock("...")),
  	},
  })
  ```

  ```java Java
  MessageCreateParams params = MessageCreateParams.builder()
      .model(Model.CLAUDE_SONNET_5_6)
      .maxTokens(20000L)
      .thinking(ThinkingConfigAdaptive.builder().build())
      .outputConfig(OutputConfig.builder()
          .effort(OutputConfig.Effort.LOW)
          .build())
      .addUserMessage("...")
      .build();

  client.messages().create(params);
  ```

  ```php PHP
  $client->messages->create(
      model: Model::CLAUDE_SONNET_5_6,
      maxTokens: 20000,
      thinking: ThinkingConfigAdaptive::with(),
      outputConfig: OutputConfig::with(effort: Effort::LOW),
      messages: [['role' => 'user', 'content' => '...']],
  );
  ```

  ```ruby Ruby
  client.messages.create(
    model: Anthropic::Model::CLAUDE_SONNET_5_6,
    max_tokens: 20000,
    thinking: Anthropic::ThinkingConfigAdaptive.new,
    output_config: { effort: Anthropic::OutputConfig::Effort::LOW },
    messages: [{ role: "user", content: "..." }]
  )
  ```

  ```rust Rust
  let params = MessageCreateParams::builder()
      .model(Model::ClaudeSonnet5_6)
      .max_tokens(20_000)
      .thinking(ThinkingConfigParam::adaptive())
      .output_config(OutputConfig::new().effort(EffortLevel::Low))
      .messages([MessageParam::user("...")])
      .build();
  client.messages().create(params).await?;
  ```
</CodeGroup>

Thinking takes time and uses output tokens. This table shows how much room to add at `low` effort for code that ran without thinking:

| Use case | Recommendation | Raise `max_tokens` by |
| ----- | ----- | ----- |
| Coding, agents, and documents | Move to Claude Sonnet 5.6. | About 16,000 |
| Classifiers | Move to Claude Sonnet 5.6. | About 1,024 |
| Chat and support | Test first, because replies can start later. | About 1,024 |

If the new limit is greater than 21,333, the SDK requires you to [stream the response](https://platform.claude.com/docs/en/build-with-claude/thinking/reference/configuration#long-requests).

If you need fast responses, try these options in order:

1. Use `low` effort.
2. If responses are still too slow, [prompt the model to think less](https://platform.claude.com/docs/en/build-with-claude/prompt-engineering/prompting-claude-sonnet-5-6#migrate-from-thinking-off). This can lower quality, especially on tasks that need reasoning.
3. Only if neither is fast enough, <Where from-model="sonnet-5-5" label="Claude Sonnet 5.5">stay on Claude Sonnet 5.5 with thinking off.</Where> <Where from-model="sonnet-5 sonnet-4-6 sonnet-4-5 sonnet-4 haiku-5-5 haiku-4-5" label="Claude Sonnet 5 or Claude Sonnet 4.6 or Claude Sonnet 4.5 or Claude Sonnet 4 or Claude Haiku 5.5 or Claude Haiku 4.5">use Claude Sonnet 5.5, which [turns thinking off](https://platform.claude.com/docs/en/build-with-claude/thinking/turn-off) with `"between_tools"` instead of `"disabled"`.</Where>

<Where from-model="sonnet-4-6 sonnet-4-5 sonnet-4 haiku-4-5" label="Claude Sonnet 4.6 or Claude Sonnet 4.5 or Claude Sonnet 4 or Claude Haiku 4.5">

### Thinking budgets return an error

Claude Sonnet 5.6 rejects `thinking: {"type": "enabled", "budget_tokens": N}` with a 400 error:

```text wrap
"thinking.type.enabled" is not supported for this model. Use "thinking.type.adaptive" and "output_config.effort" to control thinking behavior.
```

Replace the budget with adaptive thinking and an effort level. There’s no fixed mapping from a budget to a level, so test two or three levels, starting at `medium`. To keep getting thinking text, also [ask for summaries](https://platform.claude.com/docs/en/models/sonnet-5-6/migration-guide#show-thinking-text).

Before, on a model such as Claude Sonnet 4.6:

<CodeGroup>
  ```bash cURL
  curl https://api.anthropic.com/v1/messages \
    -H "Authorization: Bearer $(ant auth print-credentials --access-token)" \
    -H "anthropic-version: 2026-10-21" \
    -H "content-type: application/json" \
    -d '{
      "model": "claude-sonnet-4-6",
      "max_tokens": 16000,
      "thinking": {
        "type": "enabled",
        "budget_tokens": 10000
      },
      "messages": [
        {
          "role": "user",
          "content": "..."
        }
      ]
    }'
  ```

  ```bash CLI
  ant messages create \
    --model claude-sonnet-4-6 \
    --max-tokens 16000 \
    --thinking '{type: enabled, budget_tokens: 10000}' \
    --message '{role: user, content: "..."}'
  ```

  ```python Python
  client.messages.create(
      model="claude-sonnet-4-6",
      max_tokens=16000,
      thinking={"type": "enabled", "budget_tokens": 10000},
      messages=[{"role": "user", "content": "..."}],
  )
  ```

  ```typescript TypeScript
  await client.messages.create({
    model: "claude-sonnet-4-6",
    max_tokens: 16000,
    thinking: { type: "enabled", budget_tokens: 10000 },
    messages: [{ role: "user", content: "..." }]
  });
  ```

  ```csharp C#
  AnthropicClient client = new();

  var parameters = new MessageCreateParams
  {
      Model = Model.ClaudeSonnet4_6,
      MaxTokens = 16000,
      Thinking = new ThinkingConfigEnabled(budgetTokens: 10000),
      Messages = [new UserMessageParam { Content = "..." }]
  };

  var response = await client.Messages.Create(parameters);
  Console.WriteLine(response);
  ```

  ```go Go
  client := anthropic.NewClient()

  response, err := client.Messages.New(context.TODO(), anthropic.MessageNewParams{
  	Model:     anthropic.ModelClaudeSonnet4_6,
  	MaxTokens: 16000,
  	Thinking:  anthropic.ThinkingConfigParamOfEnabled(10000),
  	Messages: []anthropic.MessageParam{
  		anthropic.NewUserMessage(anthropic.NewTextBlock("...")),
  	},
  })
  if err != nil {
  	log.Fatal(err)
  }
  fmt.Println(response)
  ```

  ```java Java
  AnthropicClient client = AnthropicOkHttpClient.fromEnv();

  MessageCreateParams params = MessageCreateParams.builder()
      .model(Model.CLAUDE_SONNET_4_6)
      .maxTokens(16000L)
      .enabledThinking(10000L)
      .addUserMessage("...")
      .build();

  Message response = client.messages().create(params);
  IO.println(response);
  ```

  ```php PHP
  $client = new Client();

  $message = $client->messages->create(
      maxTokens: 16000,
      messages: [['role' => 'user', 'content' => '...']],
      model: Model::CLAUDE_SONNET_4_6,
      thinking: ['type' => 'enabled', 'budgetTokens' => 10000],
  );
  ```

  ```ruby Ruby
  client = Anthropic::Client.new

  message = client.messages.create(
    model: Anthropic::Model::CLAUDE_SONNET_4_6,
    max_tokens: 16000,
    thinking: {
      type: "enabled",
      budget_tokens: 10000
    },
    messages: [
      { role: "user", content: "..." }
    ]
  )
  ```

  ```rust Rust
  let params = MessageCreateParams::builder()
      .model(Model::ClaudeSonnet4_6)
      .max_tokens(16_000)
      .thinking(ThinkingConfigParam::enabled(10_000))
      .messages([MessageParam::user("...")])
      .build();
  client.messages().create(params).await?;
  ```
</CodeGroup>

After, on Claude Sonnet 5.6:

<CodeGroup>
  ```bash cURL
  curl https://api.anthropic.com/v1/messages \
    -H "Authorization: Bearer $(ant auth print-credentials --access-token)" \
    -H "anthropic-version: 2026-10-21" \
    -H "content-type: application/json" \
    -d '{
      "model": "claude-sonnet-5-6",
      "max_tokens": 16000,
      "thinking": {
        "type": "adaptive"
      },
      "output_config": {
        "effort": "medium"
      },
      "messages": [
        {
          "role": "user",
          "content": "..."
        }
      ]
    }'
  ```

  ```bash CLI
  ant messages create \
    --model claude-sonnet-5-6 \
    --max-tokens 16000 \
    --thinking '{type: adaptive}' \
    --output-config '{effort: medium}' \
    --message '{role: user, content: "..."}'
  ```

  ```python Python
  client.messages.create(
      model="claude-sonnet-5-6",
      max_tokens=16000,
      thinking={"type": "adaptive"},
      output_config={"effort": "medium"},  # or "max", "xhigh", "high", "low"
      messages=[{"role": "user", "content": "..."}],
  )
  ```

  ```typescript TypeScript
  await client.messages.create({
    model: "claude-sonnet-5-6",
    max_tokens: 16000,
    thinking: { type: "adaptive" },
    output_config: { effort: "medium" }, // or "max", "xhigh", "high", "low"
    messages: [{ role: "user", content: "..." }]
  });
  ```

  ```csharp C#
  AnthropicClient client = new();

  var parameters = new MessageCreateParams
  {
      Model = Model.ClaudeSonnet5_6,
      MaxTokens = 16000,
      Thinking = new ThinkingConfigAdaptive(),
      OutputConfig = new OutputConfig { Effort = Effort.Medium }, // or Max, Xhigh, High, Low
      Messages = [new UserMessageParam { Content = "..." }]
  };

  var response = await client.Messages.Create(parameters);
  Console.WriteLine(response);
  ```

  ```go Go
  client := anthropic.NewClient()

  response, err := client.Messages.New(context.TODO(), anthropic.MessageNewParams{
  	Model:     anthropic.ModelClaudeSonnet5_6,
  	MaxTokens: 16000,
  	Thinking: anthropic.ThinkingConfigParamUnion{
  		OfAdaptive: &anthropic.ThinkingConfigAdaptiveParam{},
  	},
  	OutputConfig: anthropic.OutputConfigParam{
  		Effort: anthropic.OutputConfigEffortMedium, // or Max, Xhigh, High, Low
  	},
  	Messages: []anthropic.MessageParam{
  		anthropic.NewUserMessage(anthropic.NewTextBlock("...")),
  	},
  })
  if err != nil {
  	log.Fatal(err)
  }
  fmt.Println(response)
  ```

  ```java Java
  AnthropicClient client = AnthropicOkHttpClient.fromEnv();

  MessageCreateParams params = MessageCreateParams.builder()
      .model(Model.CLAUDE_SONNET_5_6)
      .maxTokens(16000L)
      .thinking(ThinkingConfigAdaptive.builder().build())
      .outputConfig(OutputConfig.builder()
          .effort(OutputConfig.Effort.MEDIUM) // or MAX, XHIGH, HIGH, LOW
          .build())
      .addUserMessage("...")
      .build();

  Message response = client.messages().create(params);
  IO.println(response);
  ```

  ```php PHP
  $client = new Client();

  $message = $client->messages->create(
      maxTokens: 16000,
      messages: [['role' => 'user', 'content' => '...']],
      model: Model::CLAUDE_SONNET_5_6,
      thinking: ['type' => 'adaptive'],
      outputConfig: ['effort' => 'medium'], // or 'max', 'xhigh', 'high', 'low'
  );
  ```

  ```ruby Ruby
  client = Anthropic::Client.new

  message = client.messages.create(
    model: Anthropic::Model::CLAUDE_SONNET_5_6,
    max_tokens: 16000,
    thinking: {
      type: "adaptive"
    },
    output_config: {
      effort: "medium" # or "max", "xhigh", "high", "low"
    },
    messages: [
      { role: "user", content: "..." }
    ]
  )
  ```

  ```rust Rust
  let params = MessageCreateParams::builder()
      .model(Model::ClaudeSonnet5_6)
      .max_tokens(16_000)
      .thinking(ThinkingConfigParam::adaptive())
      .output_config(OutputConfig::new().effort(EffortLevel::Medium)) // or Max, XHigh, High, Low
      .messages([MessageParam::user("...")])
      .build();
  client.messages().create(params).await?;
  ```
</CodeGroup>

</Where>

### Responses can start with thinking blocks

Any response from Claude Sonnet 5.6 [can start with `thinking` blocks](https://platform.claude.com/docs/en/models/sonnet-5-6/whats-new-sonnet-5-6#responses-can-start-with-thinking-blocks). Check that your code handles them:

* **Read content blocks by `type`:** Code that reads `content[0].text` breaks when a `thinking` block comes first.
* **Send the blocks back:** In tool-use loops, [pass each `thinking` block back unchanged](https://platform.claude.com/docs/en/build-with-claude/thinking/reference/blocks#send-thinking-blocks-back), including empty ones.
* **Check the stop reason:** Thinking is [billed as output](https://platform.claude.com/docs/en/build-with-claude/thinking/pricing) and counts toward `max_tokens` (java, php: `maxTokens`; csharp, go: `MaxTokens`). A response can stop with [`stop_reason: "max_tokens"`](https://platform.claude.com/docs/en/build-with-claude/thinking-troubleshooting#stopped-at-max-tokens) before any text.

#### Show thinking text or progress updates

By default, a `thinking` block has a signature and no text. That hides the model’s reasoning and the [progress updates](https://platform.claude.com/docs/en/build-with-claude/thinking/progress-updates) that it writes between tool calls. <Where from-model="sonnet-5-5" label="Claude Sonnet 5.5">An interface that showed those updates with `between_tools` stops showing them.</Where> <Where from-model="sonnet-5 sonnet-4-6 sonnet-4-5 sonnet-4 haiku-5-5 haiku-4-5" label="Claude Sonnet 5 or Claude Sonnet 4.6 or Claude Sonnet 4.5 or Claude Sonnet 4 or Claude Haiku 5.5 or Claude Haiku 4.5">Your current model returns those updates in `text` blocks. On Claude Sonnet 5.6, an update longer than a sentence or two arrives in a `thinking` block, so your interface stops showing it.</Where>

To get the text, set `display` (ruby: `display_`; csharp, go: `Display`) in your [thinking configuration](https://platform.claude.com/docs/en/build-with-claude/thinking/reference/configuration#display-values) to one of these values:

* **`"updates"`:** Returns only a summary of each progress update. It requires the `thinking-display-updates-2026-08-18` beta header.
* **`"summarized"`:** Returns summaries of the reasoning along with the progress updates. <Where from-model="sonnet-4-6 sonnet-4-5 sonnet-4 haiku-4-5" label="Claude Sonnet 4.6 or Claude Sonnet 4.5 or Claude Sonnet 4 or Claude Haiku 4.5">This is your current model’s default.</Where>

Then, render `text` blocks and non-empty `thinking` blocks in the order that they arrive. You can also [ask for progress updates](https://platform.claude.com/docs/en/build-with-claude/prompt-engineering/prompting-claude-sonnet-5-6#user-facing-progress-updates) in your prompt.

### Editing earlier turns returns an error by default

When you send a thinking block back, the API [checks that nothing before it has changed](https://platform.claude.com/docs/en/models/sonnet-5-6/whats-new-sonnet-5-6#editing-earlier-turns): the system prompt, the tools, and every earlier message. By default, a request that fails this [prefix check](https://platform.claude.com/docs/en/build-with-claude/preserved-thinking/prefix-checks#prefix-check) returns a [“bound to a different conversation” 400 error](https://platform.claude.com/docs/en/api/errors#thinking-block-conversation-mismatch).

Your current model <Where from-model="sonnet-5-5 haiku-5-5" label="Claude Sonnet 5.5 or Claude Haiku 5.5">[might accept the same request](https://platform.claude.com/docs/en/build-with-claude/preserved-thinking/prefix-checks#possible-400-error)</Where> <Where from-model="sonnet-5 sonnet-4-6 sonnet-4-5 sonnet-4 haiku-4-5" label="Claude Sonnet 5 or Claude Sonnet 4.6 or Claude Sonnet 4.5 or Claude Sonnet 4 or Claude Haiku 4.5">doesn’t run the check</Where>, so code that works there can still fail. Before you switch, make your conversations append-only:

1. [Check your code for edits](https://platform.claude.com/docs/en/build-with-claude/preserved-thinking/prefix-checks#what-to-check). If a product such as the Claude Agent SDK manages your history, you [might have nothing to change](https://platform.claude.com/docs/en/build-with-claude/preserved-thinking/prefix-checks#who-is-affected).
2. Replace each edit. For example, you can [change instructions or tools without an edit](https://platform.claude.com/docs/en/build-with-claude/preserved-thinking/change-tools-or-instructions).
3. If an MCP server’s tool list can change, [pin the list](https://platform.claude.com/docs/en/agents-and-tools/mcp-connector#pin-mcp-tool-list).
4. Test on Claude Sonnet 5.6, outside a batch. A [failing batch item](https://platform.claude.com/docs/en/build-with-claude/preserved-thinking/fix-bound-to-a-different-conversation#batches) returns no error by default, and the API can drop its failing blocks.

Some steps in this guide change your system prompt or tools. <Where from-model="sonnet-5-5 haiku-5-5" label="Claude Sonnet 5.5 or Claude Haiku 5.5">Make those changes in new conversations, because the check also covers your current model’s thinking blocks. If a running conversation needs an edit or already has one, finish it on your current model or [drop the failing blocks](https://platform.claude.com/docs/en/models/sonnet-5-6/migration-guide#drop-failing-blocks).</Where> <Where from-model="sonnet-5 sonnet-4-6 sonnet-4-5 sonnet-4 haiku-4-5" label="Claude Sonnet 5 or Claude Sonnet 4.6 or Claude Sonnet 4.5 or Claude Sonnet 4 or Claude Haiku 4.5">You can make those changes as you switch. If a conversation already holds blocks from a [model with preserved thinking](https://platform.claude.com/docs/en/build-with-claude/preserved-thinking/prefix-checks#outcomes), also [drop the failing blocks](https://platform.claude.com/docs/en/models/sonnet-5-6/migration-guide#drop-failing-blocks).</Where>

#### If you can’t avoid an edit

Send the `thinking-binding-controls-2026-08-01` beta header, and set `prefix_mismatch_behavior` (java, php: `prefixMismatchBehavior`; csharp, go: `PrefixMismatchBehavior`) to `"drop_block"` until the conversation ends:

```json
{
  "model": "claude-sonnet-5-6",
  "max_tokens": 16000,
  "thinking": {
    "type": "adaptive",
    "block_binding": { "prefix_mismatch_behavior": "drop_block" }
  },
  "messages": [{ "role": "user", "content": "..." }]
}
```

The API drops the failing thinking blocks and lists them in the response’s top-level `input_transformations` (java, php: `inputTransformations`; csharp, go: `InputTransformations`) array. Treat `"drop_block"` as a stopgap, because [dropping blocks can raise output tokens](https://platform.claude.com/docs/en/build-with-claude/preserved-thinking/fix-bound-to-a-different-conversation#drop-block-cost).

<Where from-model="sonnet-5 sonnet-4-6 sonnet-4-5 sonnet-4 haiku-5-5 haiku-4-5" label="Claude Sonnet 5 or Claude Sonnet 4.6 or Claude Sonnet 4.5 or Claude Sonnet 4 or Claude Haiku 5.5 or Claude Haiku 4.5">

### Forced tool use is not supported

Claude Sonnet 5.6 rejects a `tool_choice` (java, php: `toolChoice`; csharp, go: `ToolChoice`) of type `any` or `tool` with a 400 error, including on the [token counting](https://platform.claude.com/docs/en/build-with-claude/token-counting) endpoint:

```text wrap
tool_choice: type "tool" and "any" are not supported for this model.
```

To replace forced tool use, follow these steps:

1. Send `tool_choice: {"type": "auto"}`. The model can then answer without calling the tool, so handle that case in your code.
2. Say in the prompt when to use the tool.
3. Mark the tool `strict: true`, and set `additionalProperties: false` on every object in its schema. [Strict tool use](https://platform.claude.com/docs/en/agents-and-tools/tool-use/strict-tool-use) supports a [subset of JSON Schema](https://platform.claude.com/docs/en/build-with-claude/structured-outputs/schema-rules#json-schema-limitations).
4. For the strict tool, update your [schema keywords](https://platform.claude.com/docs/en/models/sonnet-5-6/migration-guide#schema-keywords) and [response handling](https://platform.claude.com/docs/en/models/sonnet-5-6/migration-guide#schema-checks).

Before, on a model such as Claude Sonnet 5:

<CodeGroup>
  ```bash cURL
  curl https://api.anthropic.com/v1/messages \
    -H "Authorization: Bearer $(ant auth print-credentials --access-token)" \
    -H "anthropic-version: 2026-10-21" \
    -H "content-type: application/json" \
    -d '{
      "model": "claude-sonnet-5",
      "max_tokens": 1024,
      "tools": [{
        "name": "get_weather",
        "description": "Get the current weather in a given location",
        "input_schema": {
          "type": "object",
          "properties": {
            "location": {
              "type": "string",
              "description": "The city and state, e.g. San Francisco, CA"
            }
          },
          "required": ["location"],
          "additionalProperties": false
        }
      }],
      "tool_choice": {"type": "tool", "name": "get_weather"},
      "messages": [{"role": "user", "content": "What is the weather in Paris?"}]
    }'
  ```

  ```bash CLI
  ant messages create <<'YAML'
  model: claude-sonnet-5
  max_tokens: 1024
  tools:
    - name: get_weather
      description: Get the current weather in a given location
      input_schema:
        type: object
        properties:
          location:
            type: string
            description: The city and state, e.g. San Francisco, CA
        required: [location]
        additionalProperties: false
  tool_choice:
    type: tool
    name: get_weather
  messages:
    - role: user
      content: What's the weather in Paris?
  YAML
  ```

  ```python Python
  client.messages.create(
      model="claude-sonnet-5",
      max_tokens=1024,
      tools=tools,
      tool_choice={"type": "tool", "name": "get_weather"},
      messages=[{"role": "user", "content": "What's the weather in Paris?"}],
  )
  ```

  ```typescript TypeScript
  await client.messages.create({
    model: "claude-sonnet-5",
    max_tokens: 1024,
    tools,
    tool_choice: { type: "tool", name: "get_weather" },
    messages: [{ role: "user", content: "What's the weather in Paris?" }]
  });
  ```

  ```csharp C#
  await client.Messages.Create(new MessageCreateParams
  {
      Model = Model.ClaudeSonnet5,
      MaxTokens = 1024,
      Tools = [.. tools],
      ToolChoice = new ToolChoiceTool { Name = "get_weather" },
      Messages = [new UserMessageParam { Content = "What's the weather in Paris?" }],
  });
  ```

  ```go Go
  client.Messages.New(context.TODO(), anthropic.MessageNewParams{
  	Model:      anthropic.ModelClaudeSonnet5,
  	MaxTokens:  1024,
  	Tools:      tools,
  	ToolChoice: anthropic.ToolChoiceParamOfTool("get_weather"),
  	Messages: []anthropic.MessageParam{
  		anthropic.NewUserMessage(anthropic.NewTextBlock("What's the weather in Paris?")),
  	},
  })
  ```

  ```java Java
  MessageCreateParams params = MessageCreateParams.builder()
      .model(Model.CLAUDE_SONNET_5)
      .maxTokens(1024L)
      .tools(tools)
      .toolChoice(ToolChoiceTool.of("get_weather"))
      .addUserMessage("What's the weather in Paris?")
      .build();

  client.messages().create(params);
  ```

  ```php PHP
  $client->messages->create(
      model: Model::CLAUDE_SONNET_5,
      maxTokens: 1024,
      tools: $tools,
      toolChoice: ToolChoiceTool::with(name: 'get_weather'),
      messages: [['role' => 'user', 'content' => "What's the weather in Paris?"]],
  );
  ```

  ```ruby Ruby
  client.messages.create(
    model: Anthropic::Model::CLAUDE_SONNET_5,
    max_tokens: 1024,
    tools: tools,
    tool_choice: Anthropic::ToolChoiceTool.new(name: "get_weather"),
    messages: [{ role: "user", content: "What's the weather in Paris?" }]
  )
  ```

  ```rust Rust
  let params = MessageCreateParams::builder()
      .model(Model::ClaudeSonnet5)
      .max_tokens(1024)
      .tools(tools)
      .tool_choice(ToolChoice::tool("get_weather"))
      .messages([MessageParam::user("What's the weather in Paris?")])
      .build();
  client.messages().create(params).await?;
  ```
</CodeGroup>

After, on Claude Sonnet 5.6:

<CodeGroup>
  ```bash cURL
  # turn on strict tool use
  curl https://api.anthropic.com/v1/messages \
    -H "Authorization: Bearer $(ant auth print-credentials --access-token)" \
    -H "anthropic-version: 2026-10-21" \
    -H "content-type: application/json" \
    -d '{
      "model": "claude-sonnet-5-6",
      "max_tokens": 1024,
      "tools": [{
        "name": "get_weather",
        "description": "Get the current weather in a given location",
        "input_schema": {
          "type": "object",
          "properties": {
            "location": {
              "type": "string",
              "description": "The city and state, e.g. San Francisco, CA"
            }
          },
          "required": ["location"],
          "additionalProperties": false
        },
        "strict": true
      }],
      "tool_choice": {"type": "auto"},
      "messages": [{
        "role": "user",
        "content": "What is the weather in Paris? Use the get_weather tool."
      }]
    }'
  ```

  ```bash CLI
  ant messages create <<'YAML'
  model: claude-sonnet-5-6
  max_tokens: 1024
  tools:
    - name: get_weather
      description: Get the current weather in a given location
      input_schema:
        type: object
        properties:
          location:
            type: string
            description: The city and state, e.g. San Francisco, CA
        required: [location]
        additionalProperties: false
      # turn on strict tool use
      strict: true
  tool_choice:
    type: auto
  messages:
    - role: user
      content: What's the weather in Paris? Use the get_weather tool.
  YAML
  ```

  ```python Python
  client.messages.create(
      model="claude-sonnet-5-6",
      max_tokens=1024,
      # turn on strict tool use
      tools=[{**tool, "strict": True} for tool in tools],
      tool_choice={"type": "auto"},
      messages=[
          {
              "role": "user",
              "content": "What's the weather in Paris? Use the get_weather tool.",
          }
      ],
  )
  ```

  ```typescript TypeScript
  await client.messages.create({
    model: "claude-sonnet-5-6",
    max_tokens: 1024,
    // turn on strict tool use
    tools: tools.map((tool) => ({ ...tool, strict: true })),
    tool_choice: { type: "auto" },
    messages: [
      {
        role: "user",
        content: "What's the weather in Paris? Use the get_weather tool."
      }
    ]
  });
  ```

  ```csharp C#
  await client.Messages.Create(new MessageCreateParams
  {
      Model = Model.ClaudeSonnet5_6,
      MaxTokens = 1024,
      // turn on strict tool use
      Tools = [.. tools.Select(tool => tool with { Strict = true })],
      ToolChoice = new ToolChoiceAuto(),
      Messages =
      [
          new UserMessageParam
          {
              Content = "What's the weather in Paris? Use the get_weather tool.",
          },
      ],
  });
  ```

  ```go Go
  // turn on strict tool use
  var strictTools []anthropic.ToolUnionParam
  for _, tool := range tools {
  	strictTool := *tool.OfTool
  	strictTool.Strict = anthropic.Bool(true)
  	strictTools = append(strictTools, anthropic.ToolUnionParam{OfTool: &strictTool})
  }
  client.Messages.New(context.TODO(), anthropic.MessageNewParams{
  	Model:      anthropic.ModelClaudeSonnet5_6,
  	MaxTokens:  1024,
  	Tools:      strictTools,
  	ToolChoice: anthropic.ToolChoiceUnionParam{OfAuto: &anthropic.ToolChoiceAutoParam{}},
  	Messages: []anthropic.MessageParam{
  		anthropic.NewUserMessage(
  			anthropic.NewTextBlock("What's the weather in Paris? Use the get_weather tool."),
  		),
  	},
  })
  ```

  ```java Java
  MessageCreateParams params = MessageCreateParams.builder()
      .model(Model.CLAUDE_SONNET_5_6)
      .maxTokens(1024L)
      // turn on strict tool use
      .tools(tools.stream()
          .map(tool -> tool.tool()
              .map(customTool -> customTool.toBuilder()
                  .strict(true)
                  .build())
              .map(ToolUnion::ofTool)
              .orElse(tool))
          .toList())
      .toolChoice(ToolChoiceAuto.builder().build())
      .addUserMessage("What's the weather in Paris? Use the get_weather tool.")
      .build();

  client.messages().create(params);
  ```

  ```php PHP
  $client->messages->create(
      model: Model::CLAUDE_SONNET_5_6,
      maxTokens: 1024,
      // turn on strict tool use
      tools: array_map(fn (Tool $tool) => $tool->withStrict(true), $tools),
      toolChoice: ToolChoiceAuto::with(),
      messages: [
          [
              'role' => 'user',
              'content' => "What's the weather in Paris? Use the get_weather tool.",
          ],
      ],
  );
  ```

  ```ruby Ruby
  client.messages.create(
    model: Anthropic::Model::CLAUDE_SONNET_5_6,
    max_tokens: 1024,
    # turn on strict tool use
    tools: tools.map { |tool| tool.merge(strict: true) },
    tool_choice: Anthropic::ToolChoiceAuto.new,
    messages: [
      { role: "user", content: "What's the weather in Paris? Use the get_weather tool." }
    ]
  )
  ```

  ```rust Rust
  let question = MessageParam::user("What's the weather in Paris? Use the get_weather tool.");
  let params = MessageCreateParams::builder()
      .model(Model::ClaudeSonnet5_6)
      .max_tokens(1024)
      // turn on strict tool use
      .tools(tools.map(|tool| tool.strict(true)))
      .tool_choice(ToolChoice::auto())
      .messages([question])
      .build();
  client.messages().create(params).await?;
  ```
</CodeGroup>

In your own request, set an effort level and [leave room for thinking](https://platform.claude.com/docs/en/models/sonnet-5-6/migration-guide#thinking-off-use-cases), or the response can stop before the tool call. Set `strict: true` only on tools that need it. The MCP, computer use, and browser use toolsets don’t accept it.

</Where>

<Where from-model="sonnet-4-6 sonnet-4-5 sonnet-4 haiku-4-5" label="Claude Sonnet 4.6 or Claude Sonnet 4.5 or Claude Sonnet 4 or Claude Haiku 4.5">

### Sampling parameters return an error

Claude Sonnet 5.6 returns a 400 error if the request body has `temperature`, `top_p`, or `top_k`, even at their default values. Remove them, and guide the model with your prompt instead. API versions before `2026-10-21` return the error only for a non-default value, or for `temperature` and `top_p` together.

</Where>

<Where from-model="sonnet-4-5 sonnet-4 haiku-4-5" label="Claude Sonnet 4.5 or Claude Sonnet 4 or Claude Haiku 4.5">

### Prefill returns an error

Claude Sonnet 5.6 rejects a prefilled last assistant turn with a 400 error:

```text wrap
This model does not support assistant message prefill. The conversation must end with a user message.
```

Replace each prefill according to what it was for:

* **Output format:** Use [structured outputs](https://platform.claude.com/docs/en/build-with-claude/structured-outputs), and update your [schema keywords](https://platform.claude.com/docs/en/models/sonnet-5-6/migration-guide#schema-keywords) and [response handling](https://platform.claude.com/docs/en/models/sonnet-5-6/migration-guide#schema-checks). For classification, you can use tools with enum fields instead.
* **Preambles:** Ask in the system prompt for a direct answer.
* **Unwanted refusals:** Clear instructions in the user message are usually enough.
* **Continuations:** Move them to the user message, for example “Your previous response was interrupted and ended with `[previous_response]`. Continue from where you left off.”
* **Context reminders:** Put them in the user turn.

</Where>

### Structured outputs have a new stop reason for rare schema mismatches

A response that doesn’t match your schema can have the stop reason `schema_enforcement_failed`, which your current model doesn’t return. Amazon Bedrock returns an error instead. This applies to [structured outputs](https://platform.claude.com/docs/en/build-with-claude/structured-outputs) and [strict tool use](https://platform.claude.com/docs/en/agents-and-tools/tool-use/strict-tool-use). To learn more, see [Troubleshooting structured outputs](https://platform.claude.com/docs/en/build-with-claude/structured-outputs/troubleshooting#schema-enforcement-failed).

Update your requests:

* **Allow for missing values:** If the schema requires a value that your source text lacks, the model can make one up or fail to match the schema. Allow `null` for that value, such as with a `{"type": "null"}` branch in `anyOf`. Asking for `null` in your prompt isn’t enough.
* **Leave room in `max_tokens` (java, php: `maxTokens`; csharp, go: `MaxTokens`):** A response can use more output tokens than it returns. Allow about twice the output that you expect, including thinking.

Then, move to the [latest version of your SDK](https://platform.claude.com/docs/en/cli-sdks-libraries/overview#latest-versions), and update the code that reads responses:

* **Check the stop reason first:** Use a JSON output only at `end_turn`, and run tool calls only at `tool_use`.
* **Handle `schema_enforcement_failed`:** Discard the response, and retry a limited number of times.
* **Read JSON from the last `text` block:** An earlier block can hold unfinished JSON.
* **Read values by key:** Fields might not follow your schema’s order.
* **Catch parse errors:** In Python and TypeScript, `client.messages.parse()` can raise a JSON error.
* **Retry 429 and 529 errors:** The API can return them when it [compiles a JSON output schema](https://platform.claude.com/docs/en/build-with-claude/structured-outputs/schema-rules#schema-compilation).

If you stream, make two more changes:

* **Raise short idle timeouts:** Output arrives in larger pieces, with up to 30 seconds between events.
* **Discard unfinished tool calls:** If a call has no `content_block_stop` event, don’t run it or send it back. That stream can end with an `error` event.

### Most nonstandard schema keywords return an error

With structured outputs or strict tools, most [keywords that aren’t part of JSON Schema](https://platform.claude.com/docs/en/models/sonnet-5-6/whats-new-sonnet-5-6#schema-keywords) return a 400 error. Remove them, and replace `nullable` with an `anyOf` that lists the original schema and `{"type": "null"}`. Changing a tool’s schema in a running conversation [counts as an edit](https://platform.claude.com/docs/en/models/sonnet-5-6/migration-guide#keep-earlier-turns-unchanged).

The other [JSON Schema limitations](https://platform.claude.com/docs/en/build-with-claude/structured-outputs/schema-rules#json-schema-limitations) still apply, but the [complexity limits](https://platform.claude.com/docs/en/build-with-claude/structured-outputs/schema-rules#explicit-limits) are higher than on Claude 5.5 and earlier models. A request can have 256 strict tools instead of 20, and the limits on optional and union-type parameters don’t apply.

<Where from-model="sonnet-4-5 haiku-4-5" label="Claude Sonnet 4.5 or Claude Haiku 4.5">

### The `output_format` parameter can return an error

The deprecated `output_format` parameter returns a 400 error without the `structured-outputs-2025-11-13` beta header. [Move its value](https://platform.claude.com/docs/en/build-with-claude/structured-outputs#migrating-from-the-beta) to `output_config.format` (ruby: `output_config.format_`; java, php: `outputConfig.format`; csharp, go: `OutputConfig.Format`).

</Where>

### Computer use requires the toolset

Claude Sonnet 5.6 supports [computer use](https://platform.claude.com/docs/en/agents-and-tools/tool-use/computer-use-tool) through the `computer_toolset_20260801` toolset and returns a 400 error for every earlier tool version. <Where from-model="sonnet-5-5 haiku-5-5" label="Claude Sonnet 5.5 or Claude Haiku 5.5">This [affects code on Amazon Bedrock](https://platform.claude.com/docs/en/models/sonnet-5-6/whats-new-sonnet-5-6#computer-use-toolset), where your current model accepts `computer_20251124`.</Where>

To move from an earlier version, follow these steps:

1. Replace the tool with the toolset, and remove the tool’s beta header.
2. [Update your request and agent loop](https://platform.claude.com/docs/en/agents-and-tools/tool-use/computer-use-tool#migrate-from-computer-20251124). With the toolset, Claude can send several actions in one turn.
3. Remove any `fine-grained-tool-streaming-2025-05-14` beta header, which returns a 400 error with the toolset. Instead, set `eager_input_streaming: true` on each user-defined tool that needs it.

<Where from-model="sonnet-4" label="Claude Sonnet 4">

### Earlier tool versions need an update

Claude Sonnet 5.6 accepts only the `text_editor_20250728` version of the [text editor tool](https://platform.claude.com/docs/en/agents-and-tools/tool-use/text-editor-tool). Name the tool `str_replace_based_edit_tool`, and remove any code for the `undo_edit` command. If you use code execution, also [upgrade to `code_execution_20260521`](https://platform.claude.com/docs/en/agents-and-tools/tool-use/code-execution-tool#upgrade-to-latest-tool-version).

</Where>

<Where from-model="sonnet-5-5 sonnet-5 sonnet-4-6 haiku-5-5 haiku-4-5" label="Claude Sonnet 5.5 or Claude Sonnet 5 or Claude Sonnet 4.6 or Claude Haiku 5.5 or Claude Haiku 4.5">

### The advisor tool accepts fewer advisors

With the [advisor tool](https://platform.claude.com/docs/en/agents-and-tools/tool-use/advisor-tool), which is in beta, Claude Sonnet 5.6 [accepts only these advisors](https://platform.claude.com/docs/en/models/sonnet-5-6/whats-new-sonnet-5-6#advisor-tool):

* Claude Mythos 5.2, Claude Mythos 5.1, Claude Mythos 5
* Claude Fable 5.2, Claude Fable 5.1, Claude Fable 5
* Claude Opus 5.6, Claude Opus 5.5, Claude Opus 5
* Claude Sonnet 5.6 itself

Replace any other advisor, such as Claude Sonnet 5.5 or Claude Opus 4.8, or the request returns a 400 error. The advice comes back encrypted in an `advisor_redacted_result` block, so your code can’t read it.

</Where>

### Some MCP server names return an error

With the [MCP connector](https://platform.claude.com/docs/en/agents-and-tools/mcp-connector), Claude Sonnet 5.6 [rejects a server name](https://platform.claude.com/docs/en/models/sonnet-5-6/whats-new-sonnet-5-6#mcp-server-names) that’s empty, is too long, or contains an unsupported character, such as the colon in `localhost:8080`. The 400 error gives the limits. Short names made of ASCII letters, digits, hyphens, and underscores, such as `example-mcp`, need no change. To test other names, send Claude Sonnet 5.6 a request that lists those servers.

To fix a rejected name, rename the server in `mcp_servers` (java, php: `mcpServers`; csharp: `McpServers`; go: `MCPServers`) and `tools` (csharp, go: `Tools`). In a running conversation, also update the `server_name` (java, php: `serverName`; csharp, go: `ServerName`) of each `mcp_tool_use` block that you send back. Because that edits earlier turns, [use `"drop_block"`](https://platform.claude.com/docs/en/models/sonnet-5-6/migration-guide#drop-failing-blocks) until the conversation ends.

<Where from-model="sonnet-5-5 sonnet-5 sonnet-4-6 haiku-5-5" label="Claude Sonnet 5.5 or Claude Sonnet 5 or Claude Sonnet 4.6 or Claude Haiku 5.5">

### Extended batch output isn’t available

The `output-300k-2026-03-24` beta header [doesn’t raise Claude Sonnet 5.6’s output limit](https://platform.claude.com/docs/en/models/sonnet-5-6/whats-new-sonnet-5-6#extended-batch-output). In [batch requests](https://platform.claude.com/docs/en/build-with-claude/batch-processing#extended-output-beta), keep `max_tokens` (java, php: `maxTokens`; csharp, go: `MaxTokens`) at 128,000 or less, and split longer output across requests. Otherwise, the API creates the batch, but each request over the limit gets an `errored` result.

</Where>

<Where from-model="sonnet-4" label="Claude Sonnet 4">

### Responses can stop at the context window limit

When a response fills the context window, Claude Sonnet 5.6 stops with `model_context_window_exceeded`. Add that value to the code that [handles stop reasons](https://platform.claude.com/docs/en/build-with-claude/handling-stop-reasons).

</Where>

<Where from-model="sonnet-4-6 sonnet-4-5 sonnet-4 haiku-4-5" label="Claude Sonnet 4.6 or Claude Sonnet 4.5 or Claude Sonnet 4 or Claude Haiku 4.5">

### Google Cloud regional endpoints don’t serve the model

On Claude Models on Google Cloud (Google managed), regional endpoints don’t serve Claude Sonnet 5.6. Use a [global or multi-region endpoint](https://platform.claude.com/docs/en/build-with-claude/claude-models-on-google-cloud/google-managed#global-multi-region-and-regional-endpoints).

</Where>

## Other changes

These changes can affect your application even when every request succeeds:

<Where from-model="sonnet-5-5 sonnet-5 sonnet-4-6" label="Claude Sonnet 5.5 or Claude Sonnet 5 or Claude Sonnet 4.6">

* **Default effort:** A request that sets no effort level runs at `medium`, down from `high`. Set `high` to stay at that level, or [test several levels](https://platform.claude.com/docs/en/models/sonnet-5-6/migration-guide#recommended-changes).

</Where>

* **Thinking summaries:** Each summary [arrives only after the reasoning ends](https://platform.claude.com/docs/en/build-with-claude/thinking/reference/blocks#summaries-that-dont-stream). If you stream summaries, [show progress another way](https://platform.claude.com/docs/en/build-with-claude/thinking/reference/blocks#showing-progress) or replace them with [thinking titles](https://platform.claude.com/docs/en/build-with-claude/thinking/titles), which are in beta. If you use LiteLLM or a client that waits for text, [avoid timeouts while Claude thinks](https://platform.claude.com/docs/en/build-with-claude/thinking/reference/blocks#avoiding-timeouts).

* **Model switches:** When a router, rollback, or fallback [moves a conversation to another model](https://platform.claude.com/docs/en/build-with-claude/preserved-thinking#switching-models), keep sending the full history. The API drops the thinking blocks that the target model can’t read, and doesn’t bill for them.

  * **To Claude Sonnet 5.6:** Reasoning carries over only from Claude Sonnet 5.5 or earlier, Claude Opus 5.5 or earlier, and Claude Haiku 5.5 or earlier.
  * **From Claude Sonnet 5.6:** Reasoning carries over only to Claude Opus 5.6. If the conversation returns, Claude Sonnet 5.6 reads its own blocks again.

<Where from-model="sonnet-5 sonnet-4-6 sonnet-4-5 sonnet-4 haiku-4-5" label="Claude Sonnet 5 or Claude Sonnet 4.6 or Claude Sonnet 4.5 or Claude Sonnet 4 or Claude Haiku 4.5">

* **Accounts:** Claude Sonnet 5.6’s thinking blocks [work only in the account that produced them](https://platform.claude.com/docs/en/build-with-claude/preserved-thinking#account-bound-thinking) or in a linked account. In any other account, the API drops them, so replay each stored conversation through its original account.

</Where>

* **Context editing:** Unlike Claude 5.5 and earlier models, Claude Sonnet 5.6 gets no warning before [`clear_tool_uses_20250919`](https://platform.claude.com/docs/en/build-with-claude/context-editing) clears old tool results. The model might then fetch them again. Both Claude Sonnet 5.5 and Claude Sonnet 5.6 can make up cleared values. [Check that your agent keeps the results it needs](https://platform.claude.com/docs/en/build-with-claude/context-editing#using-with-the-memory-tool).
* **Removed tools:** Dropping a tool from the request mid-conversation [counts as an edit](https://platform.claude.com/docs/en/models/sonnet-5-6/migration-guide#keep-earlier-turns-unchanged). Even when that returns no error, Claude Sonnet 5.6 might keep calling the tool. Instead, [remove the tool with a `tool_removal` block](https://platform.claude.com/docs/en/build-with-claude/preserved-thinking/change-tools-or-instructions#tool-changes), which is in beta.
* **Token counts:** The API can add a different number of tokens for your system prompt and tools, so compare token usage on a few whole requests. <Where from-model="sonnet-5-5 sonnet-5 haiku-5-5" label="Claude Sonnet 5.5 or Claude Sonnet 5 or Claude Haiku 5.5">The tokenizer is the same as your current model’s.</Where>

<Where from-model="sonnet-5-5" label="Claude Sonnet 5.5">

* **Rate limits:** On the Claude API, Claude Sonnet 5.6 shares its [rate limits](https://platform.claude.com/docs/en/api/rate-limits) with Claude Sonnet 5.5, including any custom limits. It has its own [ramp limit](https://platform.claude.com/docs/en/api/rate-limits#ramp-limits), so move heavy traffic gradually.

</Where>

<Where from-model="sonnet-5 sonnet-4-6 sonnet-4-5 sonnet-4 haiku-4-5" label="Claude Sonnet 5 or Claude Sonnet 4.6 or Claude Sonnet 4.5 or Claude Sonnet 4 or Claude Haiku 4.5">

### Changes from earlier releases

Claude Sonnet 5.6 also includes these changes from models released after yours:

</Where>

<Where from-model="sonnet-4-6 sonnet-4-5 sonnet-4 haiku-4-5" label="Claude Sonnet 4.6 or Claude Sonnet 4.5 or Claude Sonnet 4 or Claude Haiku 4.5">

* **Tokenizer:** The same text produces about 30 percent more tokens, depending on the content. Revisit `max_tokens` (java, php: `maxTokens`; csharp, go: `MaxTokens`) and your cost estimates.

* **Images:** The [limits for each image](https://platform.claude.com/docs/en/build-with-claude/vision#evaluate-image-size) rise from 1,568 to 2,576 pixels on the long edge, and from 1,568 to 4,784 visual tokens.

  * **Cost:** A 2,000×1,500 image uses about 2.5 times as many tokens.
  * **Coordinates:** If you [rescale point or bounding-box coordinates](https://platform.claude.com/docs/en/build-with-claude/vision-coordinates#rescale-coordinates-when-you-cannot-pre-resize), use the higher limits. The lower ones can give wrong coordinates with no error.

* **Priority Tier:** Claude Sonnet 5.6 doesn’t support [Priority Tier](https://platform.claude.com/docs/en/api/service-tiers#supported-models). If you have a commitment, plan capacity without it.

</Where>

<Where from-model="sonnet-4-5 sonnet-4 haiku-4-5" label="Claude Sonnet 4.5 or Claude Sonnet 4 or Claude Haiku 4.5">

* **Tool input:** Tool call arguments can be escaped differently, so read them with a standard JSON parser. <Where from-model="sonnet-4" label="Claude Sonnet 4">String values also keep their trailing newlines, so check code that needs an exact match.</Where>
* **Context and output:** The [context window and output limit](https://platform.claude.com/docs/en/models/sonnet-5-6/overview) are larger. Thinking from earlier turns [stays in context](https://platform.claude.com/docs/en/build-with-claude/thinking/reference/context-and-caching#blocks-kept-by-model) and is billed as input, so long conversations can cost more.

</Where>

<Where from-model="sonnet-5 sonnet-4-6 sonnet-4-5 sonnet-4 haiku-4-5" label="Claude Sonnet 5 or Claude Sonnet 4.6 or Claude Sonnet 4.5 or Claude Sonnet 4 or Claude Haiku 4.5">

* **Prompt caching:** The [minimum cacheable prompt](https://platform.claude.com/docs/en/build-with-claude/prompt-caching#cache-limitations) drops from <Where from-model="sonnet-5 sonnet-4-6 sonnet-4-5 sonnet-4" label="Claude Sonnet 5 or Claude Sonnet 4.6 or Claude Sonnet 4.5 or Claude Sonnet 4">1,024</Where> <Where from-model="haiku-4-5" label="Claude Haiku 4.5">4,096</Where> to 512 tokens, so you can cache shorter prompts.
* **Mid-conversation changes:** Partway through a conversation, you can [add system messages](https://platform.claude.com/docs/en/build-with-claude/mid-conversation-system-messages) and, in beta, [change tools](https://platform.claude.com/docs/en/build-with-claude/mid-conversation-system-messages#mid-conversation-tool-changes).

</Where>

### Refusals and fallback

Claude Sonnet 5.6’s safety classifiers can refuse requests that your current model answers. Check for `stop_reason: "refusal"` before you read the content. The response’s `stop_details` (java, php: `stopDetails`; csharp, go: `StopDetails`) can name one of these [refusal categories](https://platform.claude.com/docs/en/build-with-claude/refusals-and-fallback/reference/categories). If you opt in to default fallback, the category determines which model retries the request:

| Category | Meaning | Default fallback |
| ----- | ----- | ----- |
| `"cyber"` | The request could enable cyber harm, such as malware or exploit development. | Claude Sonnet 5 |
| `"cryptanalysis"` | The request could help with research aimed at breaking widely used cryptography. [Benign research in math and related fields](https://platform.claude.com/docs/en/build-with-claude/refusals-and-fallback/reference/categories#math-research-refusals) can also trigger this category. | Claude Sonnet 5.5 |
| `"bio"` | The request could enable biological harm, such as dangerous lab methods. | Claude Sonnet 5.5 |
| `"frontier_llm"` | The request might involve work that could speed up frontier AI development. | Claude Sonnet 5 |
| `"reasoning_extraction"` | The request asks the model to reproduce its internal reasoning in the response text. | None |
| `"general_harms"` | The request falls under another usage-policy area. Benign work can also trigger this category. | None |

For background on `"frontier_llm"` refusals, see Anthropic’s [post on AI research safeguards](https://www.anthropic.com/news/expanding-safeguards-ai-research).

<Where from-model="sonnet-5-5" label="Claude Sonnet 5.5">

Your current model has no `"cryptanalysis"` category and no default fallback for `"bio"`. If your code branches on the category, add `"cryptanalysis"`.

</Where>

You can retry a refused request on another model in two ways:

* **On the server:** To use the default fallback, send `fallbacks: "default"` and the `server-side-fallback-2026-07-01` beta header. [Server-side fallback](https://platform.claude.com/docs/en/build-with-claude/refusals-and-fallback/server-side-fallback) is in beta on [the platforms that support it](https://platform.claude.com/docs/en/build-with-claude/refusals-and-fallback/server-side-fallback#feature-availability). The fallback model must also accept the request. For example, Claude Sonnet 5 doesn’t accept mid-conversation tool changes.
* **In your client:** Use the [SDK middleware](https://platform.claude.com/docs/en/build-with-claude/refusals-and-fallback/client-side-fallback) or [your own retry](https://platform.claude.com/docs/en/build-with-claude/refusals-and-fallback/examples/retrying-a-refused-request-on-another-model).

If you name your own fallback models or redeem a [fallback credit](https://platform.claude.com/docs/en/build-with-claude/fallback-credit) on your own retry, the permitted models are `claude-sonnet-5-5` and `claude-sonnet-5`. A `general_harms` or `reasoning_extraction` refusal stands even if you name fallback models. For `reasoning_extraction`, [change the prompt](https://platform.claude.com/docs/en/build-with-claude/refusals-and-fallback/reference/categories#reasoning-extraction) instead. For costs, see [Refusals and fallback pricing](https://platform.claude.com/docs/en/build-with-claude/refusals-and-fallback/pricing).

Some kinds of work need extra care:

* **Life sciences:** The model has a [broader biology safeguard](https://platform.claude.com/docs/en/models/sonnet-5-6/whats-new-sonnet-5-6#biology-safeguards) than Claude Sonnet 5.5. If your organization’s work gets `"bio"` refusals on the Claude API, apply to the [Life Sciences Verification Program](https://www.anthropic.com/news/life-sciences-verification-program).
* **Security:** If legitimate security work gets `"cyber"` refusals, apply to the [Cyber Verification Program](https://support.claude.com/en/articles/14604842-real-time-cyber-safeguards-on-claude-opus-and-sonnet). The program doesn’t lift cryptography refusals.
* **Cryptography and math research:** Claude Sonnet 5.6 can refuse [research in cryptography, math, and theoretical computer science](https://platform.claude.com/docs/en/build-with-claude/refusals-and-fallback/reference/categories#math-research-refusals) that might indirectly help break deployed cryptography. This includes some benign research that seems unrelated to cryptography. These refusals have the `"cryptanalysis"` category, so default fallback retries them on Claude Sonnet 5.5.

## Recommended changes

These changes help you get the best results for your cost:

* **Test several effort levels:** Compare quality and cost on your own tasks, because a level might not produce the same amount of thinking as on other models.

  * Start with `output_config.effort` (java, php: `outputConfig.effort`; csharp, go: `OutputConfig.Effort`) at `medium` (the default), or at `low` if your code ran without thinking.
  * Of the [five effort levels](https://platform.claude.com/docs/en/build-with-claude/effort#recommended-effort-levels), try `max` last. It can use many more tokens without a better result, or reach `max_tokens` (java, php: `maxTokens`; csharp, go: `MaxTokens`) and return no text.
  * To change the level mid-conversation, use per-message effort, which is in beta on [supported platforms](https://platform.claude.com/docs/en/build-with-claude/effort-per-message#feature-availability).

* **Review your prompts:** Instructions that you wrote for another model can work differently on this one.

  * Check them against [Prompting Claude Sonnet 5.6](https://platform.claude.com/docs/en/build-with-claude/prompt-engineering/prompting-claude-sonnet-5-6). <Where from-model="sonnet-4" label="Claude Sonnet 4">Also apply [Prompting best practices](https://platform.claude.com/docs/en/build-with-claude/prompt-engineering/claude-prompting-best-practices).</Where>
  * Remove [instructions to write out reasoning](https://platform.claude.com/docs/en/build-with-claude/refusals-and-fallback/reference/categories#reasoning-extraction), such as in `<thinking>` tags. They can cause a `"reasoning_extraction"` refusal.
  * Ask for a timeline if you need one, and say who will do the work. When you give the model a task, its [time estimates](https://platform.claude.com/docs/en/models/sonnet-5-6/whats-new-sonnet-5-6#time-estimates) usually assume that it does the work itself.

<Where from-model="sonnet-4-5 sonnet-4 haiku-4-5" label="Claude Sonnet 4.5 or Claude Sonnet 4 or Claude Haiku 4.5">

* **Remove beta headers:** Claude Sonnet 5.6 doesn’t need some headers that your code might send.

  * Remove `context-1m-2025-08-07`. <Where from-model="sonnet-4" label="Claude Sonnet 4">Also remove `output-128k-2025-02-19` and `token-efficient-tools-2025-02-19`.</Where>
  * Remove `interleaved-thinking-2025-05-14`. Adaptive thinking runs between tool calls automatically.
  * Replace `fine-grained-tool-streaming-2025-05-14` with [`eager_input_streaming: true`](https://platform.claude.com/docs/en/agents-and-tools/tool-use/fine-grained-tool-streaming) on each user-defined tool that needs it. With a computer use or browser use toolset, the header returns a 400 error.

</Where>

## Migration checklist

<Where from-model="sonnet-5-5" label="Claude Sonnet 5.5">

Other starting models need more steps than Claude Sonnet 5.5, so select yours under **Migrating from**.

</Where>

<Where from-model="sonnet-5-5 haiku-5-5" label="Claude Sonnet 5.5 or Claude Haiku 5.5">

If a step changes your system prompt or tools, apply it [in new conversations](https://platform.claude.com/docs/en/models/sonnet-5-6/migration-guide#keep-earlier-turns-unchanged).

</Where>

<Where from-model="sonnet-5-5" label="Claude Sonnet 5.5">

To migrate to Claude Sonnet 5.6, make these changes:

</Where>

<Where from-model="sonnet-5" label="Claude Sonnet 5">

To migrate to Claude Sonnet 5.6, make these changes:

</Where>

<Where from-model="sonnet-4-6" label="Claude Sonnet 4.6">

To migrate to Claude Sonnet 5.6, make these changes:

</Where>

<Where from-model="sonnet-4-5" label="Claude Sonnet 4.5">

To migrate to Claude Sonnet 5.6, make these changes:

</Where>

<Where from-model="sonnet-4" label="Claude Sonnet 4">

To migrate to Claude Sonnet 5.6, make these changes:

</Where>

<Where from-model="haiku-5-5" label="Claude Haiku 5.5">

To migrate to Claude Sonnet 5.6, make these changes:

</Where>

<Where from-model="haiku-4-5" label="Claude Haiku 4.5">

To migrate to Claude Sonnet 5.6, make these changes:

</Where>

* [Update the model ID](https://platform.claude.com/docs/en/models/sonnet-5-6/migration-guide#use-the-claude-sonnet-5-6-model-id), and check that your platform, deployment, region, SDK, and any gateway support it.
* [Move code that runs without thinking](https://platform.claude.com/docs/en/models/sonnet-5-6/migration-guide#turn-off-up-front-thinking) to adaptive thinking at `low` effort, and [raise its output limit](https://platform.claude.com/docs/en/models/sonnet-5-6/migration-guide#thinking-off-use-cases).

<Where from-model="sonnet-4-6 sonnet-4-5 sonnet-4 haiku-4-5" label="Claude Sonnet 4.6 or Claude Sonnet 4.5 or Claude Sonnet 4 or Claude Haiku 4.5">

* [Replace thinking budgets](https://platform.claude.com/docs/en/models/sonnet-5-6/migration-guide#sonnet-46-breaking-changes) with an effort level.

</Where>

* [Handle thinking blocks](https://platform.claude.com/docs/en/models/sonnet-5-6/migration-guide#thinking-in-responses) in responses.
* [Set the thinking display](https://platform.claude.com/docs/en/models/sonnet-5-6/migration-guide#show-thinking-text) if you show thinking text or the text between tool calls.
* [Keep earlier turns, the system prompt, and tools unchanged](https://platform.claude.com/docs/en/models/sonnet-5-6/migration-guide#keep-earlier-turns-unchanged) if you send thinking blocks back.

<Where from-model="sonnet-5 sonnet-4-6 sonnet-4-5 sonnet-4 haiku-5-5 haiku-4-5" label="Claude Sonnet 5 or Claude Sonnet 4.6 or Claude Sonnet 4.5 or Claude Sonnet 4 or Claude Haiku 5.5 or Claude Haiku 4.5">

* [Replace forced tool use](https://platform.claude.com/docs/en/models/sonnet-5-6/migration-guide#forced-tool-use) with `auto` and strict tools.

</Where>

<Where from-model="sonnet-4-6 sonnet-4-5 sonnet-4 haiku-4-5" label="Claude Sonnet 4.6 or Claude Sonnet 4.5 or Claude Sonnet 4 or Claude Haiku 4.5">

* [Remove sampling parameters](https://platform.claude.com/docs/en/models/sonnet-5-6/migration-guide#sampling-parameters), such as `temperature`.

</Where>

<Where from-model="sonnet-4-5 sonnet-4 haiku-4-5" label="Claude Sonnet 4.5 or Claude Sonnet 4 or Claude Haiku 4.5">

* [Replace assistant prefills](https://platform.claude.com/docs/en/models/sonnet-5-6/migration-guide#assistant-prefill).

</Where>

* [Handle output that fails your schema](https://platform.claude.com/docs/en/models/sonnet-5-6/migration-guide#schema-checks) if you use structured outputs or strict tools.
* [Remove nonstandard keywords](https://platform.claude.com/docs/en/models/sonnet-5-6/migration-guide#schema-keywords) from those schemas.

<Where from-model="sonnet-4-5 haiku-4-5" label="Claude Sonnet 4.5 or Claude Haiku 4.5">

* [Replace the `output_format` parameter](https://platform.claude.com/docs/en/models/sonnet-5-6/migration-guide#output-format).

</Where>

* [Move to the computer use toolset](https://platform.claude.com/docs/en/models/sonnet-5-6/migration-guide#computer-use-toolset) if you use an earlier version of the tool.

<Where from-model="sonnet-4" label="Claude Sonnet 4">

* [Update the text editor and code execution tools](https://platform.claude.com/docs/en/models/sonnet-5-6/migration-guide#tool-versions).

</Where>

<Where from-model="sonnet-5-5 sonnet-5 sonnet-4-6 haiku-5-5 haiku-4-5" label="Claude Sonnet 5.5 or Claude Sonnet 5 or Claude Sonnet 4.6 or Claude Haiku 5.5 or Claude Haiku 4.5">

* [Replace any advisor](https://platform.claude.com/docs/en/models/sonnet-5-6/migration-guide#advisor-tool) that the model rejects, and expect encrypted advice.

</Where>

* [Rename any MCP server](https://platform.claude.com/docs/en/models/sonnet-5-6/migration-guide#mcp-server-names) that the API rejects.

<Where from-model="sonnet-5-5 sonnet-5 sonnet-4-6 haiku-5-5" label="Claude Sonnet 5.5 or Claude Sonnet 5 or Claude Sonnet 4.6 or Claude Haiku 5.5">

* [Limit batch requests](https://platform.claude.com/docs/en/models/sonnet-5-6/migration-guide#extended-batch-output) to 128,000 output tokens.

</Where>

<Where from-model="sonnet-4" label="Claude Sonnet 4">

* [Handle the context window stop reason](https://platform.claude.com/docs/en/models/sonnet-5-6/migration-guide#stop-reasons).

</Where>

<Where from-model="sonnet-4-6 sonnet-4-5 sonnet-4 haiku-4-5" label="Claude Sonnet 4.6 or Claude Sonnet 4.5 or Claude Sonnet 4 or Claude Haiku 4.5">

* [Replace regional endpoints](https://platform.claude.com/docs/en/models/sonnet-5-6/migration-guide#regional-endpoints) if you call the model through Claude Models on Google Cloud (Google managed).

</Where>

* [Show progress and avoid timeouts](https://platform.claude.com/docs/en/models/sonnet-5-6/migration-guide#thinking-summaries) if you stream thinking summaries, use LiteLLM, or have a client that waits for text.
* [Send the full history](https://platform.claude.com/docs/en/models/sonnet-5-6/migration-guide#switching-models) when a conversation changes models.

<Where from-model="sonnet-5 sonnet-4-6 sonnet-4-5 sonnet-4 haiku-4-5" label="Claude Sonnet 5 or Claude Sonnet 4.6 or Claude Sonnet 4.5 or Claude Sonnet 4 or Claude Haiku 4.5">

* [Replay stored conversations](https://platform.claude.com/docs/en/models/sonnet-5-6/migration-guide#replay-thinking-blocks-through-the-producing-account) through the account that produced them.

</Where>

* [Test agents that clear tool results](https://platform.claude.com/docs/en/models/sonnet-5-6/migration-guide#context-editing-warning).
* [Use `tool_removal` blocks](https://platform.claude.com/docs/en/models/sonnet-5-6/migration-guide#other-changes) if you remove tools mid-conversation.
* [Compare token usage](https://platform.claude.com/docs/en/models/sonnet-5-6/migration-guide#other-changes) on a few whole requests.

<Where from-model="sonnet-5-5" label="Claude Sonnet 5.5">

* [Move heavy traffic gradually](https://platform.claude.com/docs/en/models/sonnet-5-6/migration-guide#other-changes) on the Claude API.

</Where>

<Where from-model="sonnet-4-6 sonnet-4-5 sonnet-4 haiku-4-5" label="Claude Sonnet 4.6 or Claude Sonnet 4.5 or Claude Sonnet 4 or Claude Haiku 4.5">

* [Budget for more text and image tokens](https://platform.claude.com/docs/en/models/sonnet-5-6/migration-guide#other-differences), and update any code that rescales image coordinates.
* [Plan capacity without Priority Tier](https://platform.claude.com/docs/en/models/sonnet-5-6/migration-guide#other-differences) if you have a commitment.

</Where>

<Where from-model="sonnet-4-5 sonnet-4 haiku-4-5" label="Claude Sonnet 4.5 or Claude Sonnet 4 or Claude Haiku 4.5">

* [Check how you parse tool input](https://platform.claude.com/docs/en/models/sonnet-5-6/migration-guide#tool-input-escaping).

</Where>

* [Handle refusals](https://platform.claude.com/docs/en/models/sonnet-5-6/migration-guide#safety-classifiers-and-fallback) in every category, and configure fallback.
* [Test several effort levels](https://platform.claude.com/docs/en/models/sonnet-5-6/migration-guide#recommended-changes), set one, and measure your cost.
* [Review your prompts](https://platform.claude.com/docs/en/models/sonnet-5-6/migration-guide#recommended-changes).

<Where from-model="sonnet-4-5 sonnet-4 haiku-4-5" label="Claude Sonnet 4.5 or Claude Sonnet 4 or Claude Haiku 4.5">

* [Remove beta headers](https://platform.claude.com/docs/en/models/sonnet-5-6/migration-guide#remove-beta-headers) that the model doesn’t need.

</Where>

* Test in a development environment before you switch production traffic.

## More on Claude Sonnet 5.6

<CardGroup cols={3}>
  <Card title="Claude Sonnet 5.6" icon="book" href="https://platform.claude.com/docs/en/models/sonnet-5-6/overview">
    Model IDs, limits, and prices.
  </Card>

  <Card title="What’s new in Claude Sonnet 5.6" icon="sparkle" href="https://platform.claude.com/docs/en/models/sonnet-5-6/whats-new-sonnet-5-6">
    Changes from Claude Sonnet 5.5.
  </Card>

  <Card title="Prompting Claude Sonnet 5.6" icon="lightbulb" href="https://platform.claude.com/docs/en/build-with-claude/prompt-engineering/prompting-claude-sonnet-5-6">
    What to change in your prompts.
  </Card>
</CardGroup>